---
title: MCP tunnels on Claude Platform
url: https://platform.claude.com/docs/en/agents-and-tools/mcp-tunnels/claude-platform/overview
description: Call your private MCP servers from Claude Managed Agents or the Messages API.
featureMetadata:
  status: research-preview
  betaHeader: mcp-client-2026-11-21
  zdr:
    eligibility: not-eligible
    note: Research preview. The Security model section of the MCP tunnels on Claude Platform page describes the data-flow boundary and subprocessor details.
  supportedModels:
    - claude-fable-5-2
    - claude-mythos-5-2
    - claude-fable-5-1
    - claude-mythos-5-1
    - claude-fable-5
    - claude-mythos-5
    - claude-mythos-preview
    - claude-opus-5-6
    - claude-opus-5-5
    - claude-opus-5
    - claude-sonnet-5-6
    - claude-sonnet-5-5
    - claude-sonnet-5
    - claude-haiku-5-5
    - claude-haiku-4-5-20251001
    - claude-opus-4-8
    - claude-opus-4-7
    - claude-opus-4-6
    - claude-sonnet-4-6
    - claude-opus-4-5-20251101
  supportedPlatforms:
    Claude API: research-preview
---

<Note>
  MCP tunnels are in research preview.

  MCP tunnels on Claude Platform are in research preview. They are provided “as-is” without any uptime, support, or continuity commitment, and they depend on a third-party network provider (Cloudflare) that makes no availability commitment for the underlying transport. Anthropic may modify or discontinue MCP tunnels at any time.

  * [Request access](https://claude.com/form/mcp-tunnels)
</Note>

On Claude Platform, an [MCP tunnel](https://platform.claude.com/docs/en/agents-and-tools/mcp-tunnels/overview) connects a workspace to your private Model Context Protocol (MCP) servers. To use those servers from claude.ai, set up a separate [MCP tunnel in Claude Enterprise](https://platform.claude.com/docs/en/agents-and-tools/mcp-tunnels/claude-enterprise/overview). That tunnel has its own network requirements and security model.

## How it works

The [tunnel stack](https://platform.claude.com/docs/en/agents-and-tools/mcp-tunnels/concepts#components) is two components that run inside your network:

* **[cloudflared](https://platform.claude.com/docs/en/agents-and-tools/mcp-tunnels/concepts#components):** Cloudflare’s open-source tunnel connector. It initiates outbound-only connections to the [tunnel edge](https://platform.claude.com/docs/en/agents-and-tools/mcp-tunnels/concepts#components) and carries encrypted traffic from Anthropic to your proxy.
* **[Proxy](https://platform.claude.com/docs/en/agents-and-tools/mcp-tunnels/concepts#components):** Anthropic’s routing component. It terminates [inner TLS](https://platform.claude.com/docs/en/agents-and-tools/mcp-tunnels/concepts#components), validates that upstream IPs fall within an allowed range, and routes each request to the correct [upstream MCP server](https://platform.claude.com/docs/en/agents-and-tools/mcp-tunnels/concepts#components) based on hostname.

Each MCP server you expose gets a hostname under your tunnel domain (for example, `docs.<your-tunnel-domain>`). You attach these hostnames to an agent in the Claude Console, or pass them to the Messages API through the [MCP connector](https://platform.claude.com/docs/en/agents-and-tools/mcp-connector).

## Prerequisites

Before deploying, make sure you have:

* A deployment target: a Kubernetes cluster, or a VM with Docker and Docker Compose.

* A tunnel. Create one in the Claude Console (see [Create a tunnel](https://platform.claude.com/docs/en/agents-and-tools/mcp-tunnels/console#create-a-tunnel)) or through the API; the Helm chart’s setup hook can also create one for you during install.

* A way for your stack to authenticate to the Tunnels API. Choose one:

  * **[Programmatic access](https://platform.claude.com/docs/en/agents-and-tools/mcp-tunnels/concepts#credential-provisioning) (recommended).** Set up [Workload Identity Federation](https://platform.claude.com/docs/en/manage-claude/workload-identity-federation) when you create the tunnel. Your stack mints short-lived API tokens from your identity provider, fetches the tunnel token, and generates and registers a CA certificate automatically. Requires permission to manage federation rules, a registered OIDC issuer, and a federation rule with the `workspace:manage_tunnels` scope.
  * **[Manual](https://platform.claude.com/docs/en/agents-and-tools/mcp-tunnels/concepts#credential-provisioning).** Supply static credentials yourself: the tunnel token from the Console and a server certificate signed by a CA you register there. See [Get the connection details](https://platform.claude.com/docs/en/agents-and-tools/mcp-tunnels/console#get-the-connection-details) and [Add a CA certificate](https://platform.claude.com/docs/en/agents-and-tools/mcp-tunnels/console#add-a-ca-certificate).

* One or more MCP servers running in your private network. See [Remote MCP servers](https://platform.claude.com/docs/en/agents-and-tools/remote-mcp-servers) for examples.

* Outbound connectivity as listed under [Network requirements](https://platform.claude.com/docs/en/agents-and-tools/mcp-tunnels/claude-platform/overview#network-requirements).

### Network requirements

| Component | Destination | Port / protocol | Used during |
| ----- | ----- | ----- | ----- |
| Setup component | `api.anthropic.com` | 443 TCP | Provisioning and token rotation |
| cloudflared | Tunnel edge (`198.41.192.0/19`, `2606:4700:a0::/44`) | 7844 TCP and UDP | Runtime |
| Proxy | Your upstream MCP servers | As configured | Runtime |

## Security model

### Security layers

Three independent layers protect every request:

| Layer | Protects against |
| ----- | ----- |
| Outer mTLS between Anthropic and the transport provider, with IP validation | Unauthorized clients reaching the tunnel |
| Inner TLS from Anthropic’s back end to your proxy | Payload inspection by the transport provider or any network intermediary |
| OAuth on each MCP server | Unauthorized use of MCP tools by authenticated tunnel traffic |

The tunnel transport runs on Cloudflare’s network. Because the proxy terminates inner TLS using a certificate that only you hold, Cloudflare cannot read request or response payloads. Anthropic does not connect to a tunnel until a CA certificate is registered, so payloads are always encrypted when they cross Cloudflare’s network. Cloudflare does receive connection metadata; see [What the transport provider can observe](https://platform.claude.com/docs/en/agents-and-tools/mcp-tunnels/claude-platform/overview#what-the-transport-provider-can-observe).

### Shared responsibility model

| Anthropic handles | Your organization handles |
| ----- | ----- |
| Tunnel access control | All content and traffic that transits your tunnel, and compliance with applicable third-party acceptable-use policies (including Cloudflare’s) |
| Validating your CA certificate before connecting to your proxy | Adherence to the deployment guidance on these pages |
| Ensuring Claude only sends requests to tunnels owned by your organization | Securing tunnel tokens and TLS private keys |
|  | Managing the server certificate and renewing it before it expires |
|  | Configuring OAuth on each MCP server |
|  | Restricting network access for the proxy and MCP servers |
|  | Notifying Anthropic if you suspect a breach |

<Warning>
  If an attacker obtains your tunnel token **and** one of your TLS private keys, they could impersonate your proxy and read MCP request payloads. Treat both as high-value secrets. See [MCP tunnels security](https://platform.claude.com/docs/en/agents-and-tools/mcp-tunnels/security) for hardening guidance.
</Warning>

### What the transport provider can observe

Cloudflare provides the outbound transport. It cannot read MCP request or response payloads, but it does receive the following connection metadata:

* the egress IP address of the host running cloudflared
* a cloudflared host fingerprint
* connection timing and byte-volume
* the `*.tunnel.anthropic.com` subdomain assigned to your tunnel

Anthropic’s agreement with Cloudflare restricts Cloudflare’s use of this telemetry. Cloudflare acts as a subprocessor for this research preview.

## Deploy a tunnel

If you’re new to MCP tunnels, start with the quickstart to get a working tunnel locally before configuring a production deployment.

<CardGroup cols={2}>
  <Card title="Quickstart" icon="rocket" href="https://platform.claude.com/docs/en/agents-and-tools/mcp-tunnels/quickstart">
    The shortest path to a working tunnel: Docker Compose with a sample MCP server.
  </Card>

  <Card title="Deploy with Helm" icon="stack" href="https://platform.claude.com/docs/en/agents-and-tools/mcp-tunnels/deploy-helm">
    Install on a Kubernetes cluster using the Anthropic Helm chart.
  </Card>

  <Card title="Deploy with Docker Compose" icon="cube" href="https://platform.claude.com/docs/en/agents-and-tools/mcp-tunnels/deploy-compose">
    Install on a VM using Docker Compose.
  </Card>
</CardGroup>

Choosing between them:

* **Deployment target**

  * **Helm** when deploying to Kubernetes
  * **Docker Compose** for a single host or local testing

* **Authentication for setup**

  * **Programmatic access** (through Workload Identity Federation) when you have an OIDC identity provider such as a Kubernetes cluster, cloud IAM, or SPIFFE
  * **Manual credentials** when you don’t, or when you’re testing

## Use the tunneled MCP servers

Once your tunnel is active (it has an active CA certificate and your tunnel stack is connected), the upstream MCP servers are reachable from Claude Managed Agents and the Messages API.

<Note>
  MCP tunnels created through the Console are not available as connectors in claude.ai.
</Note>

In both cases, the tunnel carries encrypted traffic to your MCP server but does not authenticate to it. If the upstream MCP server requires its own authentication (OAuth, bearer token), supply it the same way you would for any other MCP server; it is independent of the tunnel.

### Managed Agents (Console)

1. On the [Sessions](https://platform.claude.com/sessions) page (`platform.claude.com/sessions`) in the Claude Console, create a session and select **Create new agent** so you can edit the MCP server list.
2. Under **MCP servers**, click **MCP server** and open the dropdown menu. Tunnels in the session’s workspace that have at least one active certificate appear at the top of the list, above the public connector catalog.
3. Select the tunnel and supply the **Subdomain** that your proxy routes to a specific MCP server, and the **Path** the upstream MCP server expects. The **Resolves to** line shows the exact URL.

For the full procedure, see [Use the tunnel in an agent](https://platform.claude.com/docs/en/agents-and-tools/mcp-tunnels/console#use-the-tunnel-in-an-agent).

### Messages API

Pass the upstream MCP server’s URL in the `mcp_servers` array, the same way as any other remote MCP server. The request body and `anthropic-beta` header follow the standard [MCP connector](https://platform.claude.com/docs/en/agents-and-tools/mcp-connector) format; only the `url` is tunnel-specific. The following example uses the MCP connector’s `mcp-client-2025-11-20` beta. The [Tunnels API](https://platform.claude.com/docs/en/agents-and-tools/mcp-tunnels/reference#tunnels-api) uses a separate beta, `mcp-tunnels-2026-06-22`.

Make the request in the workspace where you created the tunnel. The request accepts any of these credentials:

* A CLI sign-in token for that workspace (see [Sign in with the CLI](https://platform.claude.com/docs/en/manage-claude/authentication#sign-in-with-the-cli) on the Authentication page)
* A Workload Identity Federation token for that workspace with the `workspace:inference` or `workspace:developer` scope
* A Developer API key scoped to that workspace
* A Developer API key scoped to the organization with the [`anthropic-workspace-id` header](https://platform.claude.com/docs/en/manage-claude/api-keys#select-a-workspace) set to that workspace

The `workspace:manage_tunnels` scope doesn’t grant access to the Messages API.

The URL’s host is `<subdomain>.<your-tunnel-domain>`. The path depends on your upstream MCP server, not the tunnel: FastMCP’s `streamable-http` transport serves at `/mcp`, and other servers might use `/` or a custom path (check the server’s documentation). The proxy forwards the path untouched.

<CodeGroup>
  ```bash cURL
  curl https://api.anthropic.com/v1/messages \
    -H "Content-Type: application/json" \
    -H "X-API-Key: $ANTHROPIC_API_KEY" \
    -H "anthropic-version: 2026-10-21" \
    -H "anthropic-beta: mcp-client-2025-11-20" \
    -d '{
      "model": "claude-opus-5-6",
      "max_tokens": 1000,
      "messages": [{"role": "user", "content": "Use the hello tool to greet tunnel."}],
      "mcp_servers": [
        {
          "type": "url",
          "url": "https://echo.YOUR_TUNNEL_DOMAIN_HERE/mcp",
          "name": "echo"
        }
      ],
      "tools": [{"type": "mcp_toolset", "mcp_server_name": "echo"}]
    }'
  ```

  ```bash CLI
  ant beta:messages create --beta mcp-client-2025-11-20 <<'YAML'
  model: claude-opus-5-6
  max_tokens: 1000
  messages:
    - role: user
      content: Use the hello tool to greet tunnel.
  mcp_servers:
    - type: url
      url: https://echo.YOUR_TUNNEL_DOMAIN_HERE/mcp
      name: echo
  tools:
    - type: mcp_toolset
      mcp_server_name: echo
  YAML
  ```

  ```python Python
  client = anthropic.Anthropic()

  response = client.beta.messages.create(
      model="claude-opus-5-6",
      max_tokens=1000,
      messages=[{"role": "user", "content": "Use the hello tool to greet tunnel."}],
      mcp_servers=[
          {
              "type": "url",
              "url": "https://echo.YOUR_TUNNEL_DOMAIN_HERE/mcp",
              "name": "echo",
          }
      ],
      tools=[{"type": "mcp_toolset", "mcp_server_name": "echo"}],
      betas=["mcp-client-2025-11-20"],
  )

  print(response)
  ```

  ```typescript TypeScript
  const anthropic = new Anthropic();

  const response = await anthropic.beta.messages.create({
    model: "claude-opus-5-6",
    max_tokens: 1000,
    messages: [
      {
        role: "user",
        content: "Use the hello tool to greet tunnel."
      }
    ],
    mcp_servers: [
      {
        type: "url",
        url: "https://echo.YOUR_TUNNEL_DOMAIN_HERE/mcp",
        name: "echo"
      }
    ],
    tools: [
      {
        type: "mcp_toolset",
        mcp_server_name: "echo"
      }
    ],
    betas: ["mcp-client-2025-11-20"]
  });

  console.log(response);
  ```

  ```csharp C#
  AnthropicClient client = new();

  var parameters = new MessageCreateParams
  {
      Model = Messages::Model.ClaudeOpus5_6,
      MaxTokens = 1000,
      Messages = new List<BetaMessageParam>
      {
          new BetaUserMessageParam { Content = "Use the hello tool to greet tunnel." }
      },
      McpServers = new List<BetaRequestMcpServerUrlDefinition>
      {
          new()
          {
              Url = "https://echo.YOUR_TUNNEL_DOMAIN_HERE/mcp",
              Name = "echo"
          }
      },
      Tools = new List<BetaToolUnion>
      {
          new BetaMcpToolset("echo")
      },
      Betas = ["mcp-client-2025-11-20"]
  };

  var message = await client.Beta.Messages.Create(parameters);
  Console.WriteLine(message);
  ```

  ```go Go
  client := anthropic.NewClient()

  response, err := client.Beta.Messages.New(context.TODO(), anthropic.BetaMessageNewParams{
  	Model:     anthropic.ModelClaudeOpus5_6,
  	MaxTokens: 1000,
  	Messages: []anthropic.BetaMessageParam{
  		anthropic.NewBetaUserMessage(anthropic.NewBetaTextBlock("Use the hello tool to greet tunnel.")),
  	},
  	MCPServers: []anthropic.BetaRequestMCPServerURLDefinitionParam{
  		{
  			URL:  "https://echo.YOUR_TUNNEL_DOMAIN_HERE/mcp",
  			Name: "echo",
  		},
  	},
  	Tools: []anthropic.BetaToolUnionParam{
  		{OfMCPToolset: &anthropic.BetaMCPToolsetParam{
  			MCPServerName: "echo",
  		}},
  	},
  	Betas: []anthropic.AnthropicBeta{
  		anthropic.AnthropicBetaMCPClient2025_11_20,
  	},
  })
  if err != nil {
  	log.Fatal(err)
  }
  fmt.Println(response)
  ```

  ```java Java
  import com.anthropic.models.beta.messages.BetaMcpToolset;
  // ...
  import com.anthropic.models.beta.messages.BetaRequestMcpServerUrlDefinition;
  // ...

  void main() {
      AnthropicClient client = AnthropicOkHttpClient.fromEnv();

      MessageCreateParams params = MessageCreateParams.builder()
          .model(Model.CLAUDE_OPUS_5_6)
          .maxTokens(1000L)
          .addUserMessage("Use the hello tool to greet tunnel.")
          .addMcpServer(BetaRequestMcpServerUrlDefinition.builder()
              .url("https://echo.YOUR_TUNNEL_DOMAIN_HERE/mcp")
              .name("echo")
              .build())
          .addTool(BetaMcpToolset.builder()
              .mcpServerName("echo")
              .build())
          .addBeta("mcp-client-2025-11-20")
          .build();

      BetaMessage response = client.beta().messages().create(params);
      IO.println(response);
  }
  ```

  ```php PHP
  $client = new Client();

  $message = $client->beta->messages->create(
      maxTokens: 1000,
      messages: [
          ['role' => 'user', 'content' => 'Use the hello tool to greet tunnel.']
      ],
      model: 'claude-opus-5-6',
      mcpServers: [
          [
              'type' => 'url',
              'url' => 'https://echo.YOUR_TUNNEL_DOMAIN_HERE/mcp',
              'name' => 'echo',
          ],
      ],
      tools: [
          [
              'type' => 'mcp_toolset',
              'mcpServerName' => 'echo',
          ],
      ],
      betas: ['mcp-client-2025-11-20'],
  );

  echo $message;
  ```

  ```ruby Ruby
  client = Anthropic::Client.new

  response = client.beta.messages.create(
    model: "claude-opus-5-6",
    max_tokens: 1000,
    messages: [
      { role: "user", content: "Use the hello tool to greet tunnel." }
    ],
    mcp_servers: [
      {
        type: "url",
        url: "https://echo.YOUR_TUNNEL_DOMAIN_HERE/mcp",
        name: "echo"
      }
    ],
    tools: [
      {
        type: "mcp_toolset",
        mcp_server_name: "echo"
      }
    ],
    betas: ["mcp-client-2025-11-20"]
  )

  puts response
  ```

  ```rust Rust
  let client = Client::from_env()?;

  let server = BetaRequestMcpServerUrlDefinition::builder()
      .name("echo")
      .url("https://echo.YOUR_TUNNEL_DOMAIN_HERE/mcp")
      .build();
  let question = BetaMessageParam::user("Use the hello tool to greet tunnel.");
  let params = MessageCreateParams::builder()
      .model(Model::ClaudeOpus5_6)
      .max_tokens(1000)
      .messages([question])
      .add_mcp_server(server)
      .add_tool(BetaMcpToolset::new("echo"))
      .add_beta(AnthropicBeta::McpClient2025_11_20)
      .build();
  let response = client.beta().messages().create(params).await?;
  println!("{response:#?}");
  ```
</CodeGroup>

For authenticating to the upstream MCP server (`authorization_token`) and other `mcp_servers` options, see [MCP connector](https://platform.claude.com/docs/en/agents-and-tools/mcp-connector).

## Next steps

<CardGroup cols={2}>
  <Card title="Security" icon="lock" href="https://platform.claude.com/docs/en/agents-and-tools/mcp-tunnels/security">
    Hardening guidance, credential rotation, and breach response.
  </Card>

  <Card title="Troubleshooting" icon="wrench" href="https://platform.claude.com/docs/en/agents-and-tools/mcp-tunnels/troubleshooting">
    Diagnose connectivity, TLS, and routing issues.
  </Card>

  <Card title="Reference" icon="book" href="https://platform.claude.com/docs/en/agents-and-tools/mcp-tunnels/reference">
    Proxy config fields, the Tunnels API, certificate requirements, and the setup component.
  </Card>

  <Card title="MCP connector" icon="link" href="https://platform.claude.com/docs/en/agents-and-tools/mcp-connector">
    Use tunneled servers from the Messages API.
  </Card>
</CardGroup>

## Availability

MCP tunnels are in research preview on every model.

### API support

#### Claude API

| API | Status | Models |
| ----- | ----- | ----- |
| [Messages API](https://platform.claude.com/docs/en/build-with-claude/working-with-messages) | Research preview | [All models](https://platform.claude.com/docs/en/models/overview) |
| [Managed Agents](https://platform.claude.com/docs/en/managed-agents/overview) | Research preview | All models |

### Required beta headers

[Beta headers overview](https://platform.claude.com/docs/en/api/beta-headers)

Beta headers allow you to access experimental features and new model capabilities before they become part of the standard API.

| Header | APIs |
| ----- | ----- |
| `mcp-client-2026-11-21` or `mcp-client-2026-09-15` or `mcp-client-2025-11-20` | [Messages API](https://platform.claude.com/docs/en/build-with-claude/working-with-messages) |

### Data handling

[Data handling overview](https://platform.claude.com/docs/en/manage-claude/api-and-data-retention#feature-eligibility)

| Item | Zero data retention | HIPAA |
| ----- | ----- | ----- |
| Status | Not eligible | Not eligible |
| Details | Research preview. The Security model section of the MCP tunnels on Claude Platform page describes the data-flow boundary and subprocessor details. | — |

Applicable endpoints:

* `/v1/tunnels`