---
title: MCP tunnels quickstart for Claude Platform
url: https://platform.claude.com/docs/en/agents-and-tools/mcp-tunnels/quickstart
description: Connect Claude to a private MCP server using a local Docker Compose deployment.
---

<Note>
  MCP tunnels on Claude Platform are in research preview. [Request access](https://claude.com/form/mcp-tunnels) to try them. For Claude Enterprise, see [MCP tunnels in Claude Enterprise](https://platform.claude.com/docs/en/agents-and-tools/mcp-tunnels/claude-enterprise/overview).
</Note>

This quickstart takes you from creating a tunnel to Claude calling a private MCP server through it. It uses Docker Compose with [manual](https://platform.claude.com/docs/en/agents-and-tools/mcp-tunnels/concepts#credential-provisioning) credential provisioning, which is the shortest path for local testing. For production deployments, see [Deploy with Helm](https://platform.claude.com/docs/en/agents-and-tools/mcp-tunnels/deploy-helm) or [Deploy with Docker Compose](https://platform.claude.com/docs/en/agents-and-tools/mcp-tunnels/deploy-compose).

## What you’ll build

A two-container [tunnel stack](https://platform.claude.com/docs/en/agents-and-tools/mcp-tunnels/concepts#components) (the [proxy](https://platform.claude.com/docs/en/agents-and-tools/mcp-tunnels/concepts#components) and [cloudflared](https://platform.claude.com/docs/en/agents-and-tools/mcp-tunnels/concepts#components)) plus a sample MCP server running alongside it. When everything is running, the sample server is reachable from Claude at `https://echo.<your-tunnel-domain>/mcp` even though nothing is listening on a public port.

## What you need

* [Docker and Docker Compose](https://docs.docker.com/get-docker/) on a machine with outbound internet access.
* A role in the [Claude Console](https://platform.claude.com/) that can manage MCP tunnels. See the [Console guide prerequisites](https://platform.claude.com/docs/en/agents-and-tools/mcp-tunnels/console#prerequisites).
* [OpenSSL](https://openssl-library.org/source/) 1.1.1 or later. Preinstalled on macOS and most Linux distributions. On Windows, install it separately (the `openssl` binary must be on your `PATH`).

<Steps>
  <Step title="Create a tunnel">
    In the Claude Console, go to the [MCP tunnels](https://platform.claude.com/workspaces/default/resources/mcp-tunnels) page (`platform.claude.com/workspaces/default/resources/mcp-tunnels`). Each tunnel belongs to one workspace. Select the workspace you want in the workspace picker in the sidebar. Click **New tunnel** and give it a name. Leave **Set up programmatic access** off; this quickstart uses manual credential provisioning.

    After it’s created, open the tunnel. Copy two values from the **Connection** section:

    * **Domain** (looks like `abcd1234.tunnel.anthropic.com`)
    * **Token** (click the eye icon, then copy)
  </Step>

  <Step title="Set up the deployment directory">
    <Tabs>
      <Tab title="macOS / Linux">
        ```bash
        mkdir -p mcp-tunnel/{config,data}
        cd mcp-tunnel
        export TUNNEL_DOMAIN=YOUR_TUNNEL_DOMAIN_HERE   # from step 1
        export TUNNEL_TOKEN='eyJ...'            # from step 1
        ```
      </Tab>

      <Tab title="Windows (PowerShell)">
        ```powershell
        New-Item -ItemType Directory -Force -Path mcp-tunnel/config, mcp-tunnel/data | Out-Null
        Set-Location mcp-tunnel
        $env:TUNNEL_DOMAIN = "YOUR_TUNNEL_DOMAIN_HERE"   # from step 1
        $env:TUNNEL_TOKEN  = "eyJ..."             # from step 1
        ```
      </Tab>
    </Tabs>
  </Step>

  <Step title="Generate a CA and server certificate">
    The proxy terminates [inner TLS](https://platform.claude.com/docs/en/agents-and-tools/mcp-tunnels/concepts#components) using a certificate signed by a CA you control. Generate both:

    <Tabs>
      <Tab title="macOS / Linux">
        ```bash
        openssl req -x509 -newkey rsa:2048 -nodes \
          -keyout data/ca.key -out data/ca.crt \
          -days 3650 -subj "/CN=mcp-tunnel-ca" \
          -addext "basicConstraints=critical,CA:TRUE" \
          -addext "keyUsage=critical,keyCertSign,cRLSign" \
          -addext "subjectKeyIdentifier=hash"

        cat > data/tls.ext <<EOF
        subjectAltName = DNS:${TUNNEL_DOMAIN},DNS:*.${TUNNEL_DOMAIN}
        authorityKeyIdentifier = keyid,issuer
        extendedKeyUsage = serverAuth
        EOF

        openssl req -newkey rsa:2048 -nodes \
          -keyout data/tls.key -out /tmp/server.csr \
          -subj "/CN=${TUNNEL_DOMAIN}"
        openssl x509 -req -in /tmp/server.csr \
          -CA data/ca.crt -CAkey data/ca.key -CAcreateserial \
          -out data/tls.crt -days 90 -extfile data/tls.ext

        chmod 644 data/tls.key
        ```
      </Tab>

      <Tab title="Windows (PowerShell)">
        ```powershell
        openssl req -x509 -newkey rsa:2048 -nodes `
          -keyout data/ca.key -out data/ca.crt `
          -days 3650 -subj "/CN=mcp-tunnel-ca" `
          -addext "basicConstraints=critical,CA:TRUE" `
          -addext "keyUsage=critical,keyCertSign,cRLSign" `
          -addext "subjectKeyIdentifier=hash"

        @"
        subjectAltName = DNS:$env:TUNNEL_DOMAIN,DNS:*.$env:TUNNEL_DOMAIN
        authorityKeyIdentifier = keyid,issuer
        extendedKeyUsage = serverAuth
        "@ | Set-Content -NoNewline -Encoding ascii -Path data/tls.ext

        openssl req -newkey rsa:2048 -nodes `
          -keyout data/tls.key -out data/server.csr `
          -subj "/CN=$env:TUNNEL_DOMAIN"
        openssl x509 -req -in data/server.csr `
          -CA data/ca.crt -CAkey data/ca.key -CAcreateserial `
          -out data/tls.crt -days 90 -extfile data/tls.ext
        ```
      </Tab>
    </Tabs>

    Back in the Console, on the tunnel detail page, click **Add certificate** and upload `data/ca.crt` (or paste its contents). The **Needs certificate** badge next to the tunnel’s name goes away.
  </Step>

  <Step title="Write the sample MCP server">
    <Tabs>
      <Tab title="macOS / Linux">
        ```bash
        cat > hello_server.py <<'EOF'
        from mcp.server import MCPServer

        mcp = MCPServer("hello-server")


        @mcp.tool()
        def hello(name: str = "world") -> str:
            """Say hello to someone."""
            return f"Hello, {name}!"


        if __name__ == "__main__":
            mcp.run(transport="streamable-http", host="0.0.0.0", port=9000, stateless_http=True)
        EOF
        ```
      </Tab>

      <Tab title="Windows (PowerShell)">
        ```powershell
        @'
        from mcp.server import MCPServer

        mcp = MCPServer("hello-server")


        @mcp.tool()
        def hello(name: str = "world") -> str:
            """Say hello to someone."""
            return f"Hello, {name}!"


        if __name__ == "__main__":
            mcp.run(transport="streamable-http", host="0.0.0.0", port=9000, stateless_http=True)
        '@ | Set-Content -NoNewline -Encoding ascii -Path hello_server.py
        ```
      </Tab>
    </Tabs>
  </Step>

  <Step title="Write the proxy config and compose file">
    <Tabs>
      <Tab title="macOS / Linux">
        ```bash
        cat > config/mcp-proxy.yaml <<EOF
        listen_addr: ":8080"
        tunnel_domain: ${TUNNEL_DOMAIN}
        tls:
          cert_file: /data/tls.crt
          key_file: /data/tls.key
        routes:
          echo: http://hello-mcp:9000
        EOF

        cat > docker-compose.yaml <<'EOF'
        services:
          mcp-proxy:
            image: us-docker.pkg.dev/anthropic-public-registry/images/mcp-proxy@sha256:d243d30642d39857a0579e465cb3b9bf3ae7c1141e83143bb6856777a31467a5
            volumes:
              - ./config/mcp-proxy.yaml:/etc/mcp-gateway/config.yaml:ro
              - ./data:/data:ro
            restart: unless-stopped

          cloudflared:
            image: cloudflare/cloudflared@sha256:0e56c13c7058fcef9c4f0e7d83372f82330548dbf8f8b366f3d8b506526d93b2
            command: tunnel --no-autoupdate run --url http://localhost:8080
            environment:
              - TUNNEL_TOKEN
            network_mode: "service:mcp-proxy"
            restart: unless-stopped

          hello-mcp:
            image: python:3.13-slim
            working_dir: /app
            volumes:
              - ./hello_server.py:/app/hello_server.py:ro
            command: sh -c "pip install --quiet mcp && python hello_server.py"
            restart: unless-stopped
        EOF
        ```
      </Tab>

      <Tab title="Windows (PowerShell)">
        ```powershell
        @"
        listen_addr: ":8080"
        tunnel_domain: $env:TUNNEL_DOMAIN
        tls:
          cert_file: /data/tls.crt
          key_file: /data/tls.key
        routes:
          echo: http://hello-mcp:9000
        "@ | Set-Content -NoNewline -Encoding ascii -Path config/mcp-proxy.yaml

        @'
        services:
          mcp-proxy:
            image: us-docker.pkg.dev/anthropic-public-registry/images/mcp-proxy@sha256:d243d30642d39857a0579e465cb3b9bf3ae7c1141e83143bb6856777a31467a5
            volumes:
              - ./config/mcp-proxy.yaml:/etc/mcp-gateway/config.yaml:ro
              - ./data:/data:ro
            restart: unless-stopped

          cloudflared:
            image: cloudflare/cloudflared@sha256:0e56c13c7058fcef9c4f0e7d83372f82330548dbf8f8b366f3d8b506526d93b2
            command: tunnel --no-autoupdate run --url http://localhost:8080
            environment:
              - TUNNEL_TOKEN
            network_mode: "service:mcp-proxy"
            restart: unless-stopped

          hello-mcp:
            image: python:3.13-slim
            working_dir: /app
            volumes:
              - ./hello_server.py:/app/hello_server.py:ro
            command: sh -c "pip install --quiet mcp && python hello_server.py"
            restart: unless-stopped
        '@ | Set-Content -NoNewline -Encoding ascii -Path docker-compose.yaml
        ```
      </Tab>
    </Tabs>
  </Step>

  <Step title="Start it">
    <Tabs>
      <Tab title="macOS / Linux">
        ```bash
        docker compose up -d
        docker compose logs mcp-proxy | grep "route configured"
        docker compose logs cloudflared | grep "Registered tunnel connection"
        ```
      </Tab>

      <Tab title="Windows (PowerShell)">
        ```powershell
        docker compose up -d
        docker compose logs mcp-proxy | Select-String "route configured"
        docker compose logs cloudflared | Select-String "Registered tunnel connection"
        ```
      </Tab>
    </Tabs>

    You should see one `route configured` line for `echo` and four `Registered tunnel connection` lines. The containers take a few seconds to start; rerun the log commands if they come back empty.
  </Step>

  <Step title="Call it from Claude">
    In the Console, go to the [Sessions](https://platform.claude.com/sessions) page (`platform.claude.com/sessions`) and click **Create session**. From the **Agent** dropdown menu, select **Create new agent**, give the agent a name, and keep the prefilled model. Under **MCP servers**, click **MCP server**, select your tunnel, and set **Subdomain** to `echo` and **Path** to `mcp`. The sample server requires no authentication, so ignore **Connect** or **Needs vault** on the card. Select an environment. If a warning says that the environment blocks MCP servers, see [Use the tunnel in an agent](https://platform.claude.com/docs/en/agents-and-tools/mcp-tunnels/console#use-the-tunnel-in-an-agent). Click **Create session**, then ask:

    > Use the hello tool to greet tunnel.

    You should see a tool call followed by its result.
  </Step>
</Steps>

## Next steps

The tunnel is verified end to end. To swap in your own MCP server, add it to `docker-compose.yaml` (or run it on the same Docker network), add a route for it in `config/mcp-proxy.yaml`, then restart the proxy (`docker compose restart mcp-proxy`).

For production deployments:

<CardGroup cols={2}>
  <Card title="Deploy with Docker Compose" icon="cube" href="https://platform.claude.com/docs/en/agents-and-tools/mcp-tunnels/deploy-compose">
    Hardened single-host deployment, with or without programmatic access.
  </Card>

  <Card title="Deploy with Helm" icon="stack" href="https://platform.claude.com/docs/en/agents-and-tools/mcp-tunnels/deploy-helm">
    Kubernetes deployment with automatic credential management.
  </Card>
</CardGroup>