---
title: Deploy MCP tunnels for Claude Platform with Docker Compose
url: https://platform.claude.com/docs/en/agents-and-tools/mcp-tunnels/deploy-compose
description: Install the MCP tunnel stack on a VM using Docker Compose.
---

<Note>
  MCP tunnels on Claude Platform are in research preview. [Request access](https://claude.com/form/mcp-tunnels) to try them. For Claude Enterprise, see [MCP tunnels in Claude Enterprise](https://platform.claude.com/docs/en/agents-and-tools/mcp-tunnels/claude-enterprise/overview).
</Note>

This guide deploys the [tunnel stack](https://platform.claude.com/docs/en/agents-and-tools/mcp-tunnels/concepts#components) as hardened containers on a single host. The same configuration can be replicated across multiple hosts for availability.

## Before you start

You need:

* **A tunnel.** With programmatic access, the [setup component](https://platform.claude.com/docs/en/agents-and-tools/mcp-tunnels/concepts#components) creates one for you when you don’t supply a tunnel ID; to attach to an existing tunnel instead, [create it in the Claude Console](https://platform.claude.com/docs/en/agents-and-tools/mcp-tunnels/console#create-a-tunnel) and record the tunnel ID (`tnl_...`). Manual provisioning always starts from a Console-created tunnel.

* **A way for the host to authenticate to the Tunnels API.**

  * **Programmatic access (recommended).** Turn on **Set up programmatic access** when creating the tunnel so the setup component can authenticate through Workload Identity Federation. If you’re letting the setup component create the tunnel, create the federation rule directly on the [Workload identity](https://platform.claude.com/keys/workload-identity) page (`platform.claude.com/keys/workload-identity`) in the Claude Console instead. Record the federation rule ID (`fdrl_...`) and your organization ID.
  * **Manual.** Skip programmatic access. You’ll [get the tunnel token from the Console](https://platform.claude.com/docs/en/agents-and-tools/mcp-tunnels/console#get-the-connection-details), generate a CA and server certificate yourself, and [register the CA in the Console](https://platform.claude.com/docs/en/agents-and-tools/mcp-tunnels/console#add-a-ca-certificate).

* **A host with Docker and Docker Compose** installed. The manual flow also requires `openssl` (1.1.1 or later).

* **Outbound network connectivity** from the host to `api.anthropic.com` (443 TCP) and the [tunnel edge](https://platform.claude.com/docs/en/agents-and-tools/mcp-tunnels/concepts#components) (7844 TCP and UDP). See the full [network requirements](https://platform.claude.com/docs/en/agents-and-tools/mcp-tunnels/claude-platform/overview#network-requirements).

* **One or more MCP servers** running and reachable from the host on the addresses you’ll configure under `routes`. If you don’t have one yet, [use the sample server](https://platform.claude.com/docs/en/agents-and-tools/mcp-tunnels/deploy-compose#optional-use-a-sample-mcp-server).

## Optional: Use a sample MCP server

If you don’t have an MCP server available for testing, use this minimal one:

```bash
mkdir -p mcp-tunnel
cat > mcp-tunnel/hello_server.py <<'EOF'
from mcp.server import MCPServer

mcp = MCPServer("hello-server")


@mcp.tool()
def hello(name: str = "world") -> str:
    """Say hello to someone."""
    return f"Hello, {name}!"


if __name__ == "__main__":
    mcp.run(transport="streamable-http", host="0.0.0.0", port=9000, stateless_http=True)
EOF
```

The following Install steps `cd` into `mcp-tunnel/` and note where to add the corresponding service and route.

## Install

This guide provides one reference approach using Docker Compose. You are responsible for adapting it to meet your organization’s security requirements.

<Tabs>
  <Tab title="With programmatic access">
    This path requires the host to have an OIDC identity provider (such as a cloud VM metadata server or SPIFFE). If it doesn’t, use the **Without programmatic access** tab instead.

    The setup component uses Workload Identity Federation to fetch the tunnel token, generate a CA and server certificate, and register the CA with Anthropic.

    <Steps>
      <Step title="Prepare the deployment directory">
        ```bash
        mkdir -p mcp-tunnel/{config,data}
        cd mcp-tunnel
        sudo chown 65532:65532 data
        ```

        The containers run as the non-root UID `65532` and need write access to `data/`.
      </Step>

      <Step title="Write docker-compose.yaml">
        The compose file pins images by SHA-256 digest, runs every container as non-root with a read-only filesystem, drops all Linux capabilities, and disables privilege escalation.

        ```bash
        cat > docker-compose.yaml <<'EOF'
        services:
          setup:
            image: us-docker.pkg.dev/anthropic-public-registry/images/mcp-proxy@sha256:d243d30642d39857a0579e465cb3b9bf3ae7c1141e83143bb6856777a31467a5
            entrypoint: ["/setup"]
            command:
              - init
              - --api-url=https://api.anthropic.com
              - --output=dir:/data
              - --token-version=1
            environment:
              - TUNNEL_ID
              - ANTHROPIC_FEDERATION_RULE_ID
              - ANTHROPIC_ORGANIZATION_ID
              - ANTHROPIC_WORKSPACE_ID
              - ANTHROPIC_IDENTITY_TOKEN
            volumes:
              - ./data:/data
            user: "65532:65532"
            read_only: true
            security_opt:
              - no-new-privileges:true
            cap_drop:
              - ALL
            profiles: ["setup"]

          cloudflared:
            image: cloudflare/cloudflared@sha256:0e56c13c7058fcef9c4f0e7d83372f82330548dbf8f8b366f3d8b506526d93b2
            command: tunnel --no-autoupdate run --url http://localhost:8080
            environment:
              - TUNNEL_TOKEN
            # Share the proxy's netns so localhost:8080 reaches it.
            network_mode: "service:mcp-proxy"
            restart: unless-stopped
            user: "65532:65532"
            read_only: true
            security_opt:
              - no-new-privileges:true
            cap_drop:
              - ALL
            stop_grace_period: 30s
            logging:
              options:
                max-size: "10m"
                max-file: "3"

          mcp-proxy:
            image: us-docker.pkg.dev/anthropic-public-registry/images/mcp-proxy@sha256:d243d30642d39857a0579e465cb3b9bf3ae7c1141e83143bb6856777a31467a5
            volumes:
              - ./config/mcp-proxy.yaml:/etc/mcp-gateway/config.yaml:ro
              - ./data:/data:ro
            restart: unless-stopped
            user: "65532:65532"
            read_only: true
            security_opt:
              - no-new-privileges:true
            cap_drop:
              - ALL
            stop_grace_period: 30s
            logging:
              options:
                max-size: "10m"
                max-file: "3"
        EOF
        ```

        If you’re using the [sample MCP server](https://platform.claude.com/docs/en/agents-and-tools/mcp-tunnels/deploy-compose#optional-use-a-sample-mcp-server), append it as a service:

        ```bash
        cat >> docker-compose.yaml <<'EOF'

          hello-mcp:
            image: python:3.13-slim
            working_dir: /app
            volumes:
              - ./hello_server.py:/app/hello_server.py:ro
            command: sh -c "pip install --quiet mcp && python hello_server.py"
            restart: unless-stopped
        EOF
        ```
      </Step>

      <Step title="Provision the tunnel">
        Set the identifiers. Leave `TUNNEL_ID` unset to have the setup component create a tunnel; set it to attach to an existing tunnel from the [Console](https://platform.claude.com/docs/en/agents-and-tools/mcp-tunnels/console#create-a-tunnel):

        ```bash
        # export TUNNEL_ID=tnl_...   # set to attach to an existing tunnel
        export ANTHROPIC_FEDERATION_RULE_ID=fdrl_...
        export ANTHROPIC_ORGANIZATION_ID=00000000-0000-0000-0000-000000000000
        ```

        If your federation rule is scoped to a workspace other than your organization’s default, also set `ANTHROPIC_WORKSPACE_ID=wrkspc_...`; the setup component uses the default workspace otherwise. An auto-created tunnel is created in that workspace.

        Set `ANTHROPIC_IDENTITY_TOKEN` to an OIDC JWT from this host’s identity provider. Follow the [WIF guide for your provider](https://platform.claude.com/docs/en/manage-claude/workload-identity-federation#identity-providers) to register the issuer, set the rule’s subject, and mint the token; the rule’s audience must match the audience you request when minting.

        Run the setup component:

        ```bash
        docker compose run --rm setup
        ```

        `setup init` is idempotent over `data/`: re-running it reuses the tunnel ID and CA already stored there and never creates a second tunnel. A new CA is generated and registered only when `data/` is empty or `TUNNEL_ID` has changed; in that case the cap of two active certificates applies, so revoke one in the Console first if both slots are filled.

        See [Setup component authentication failures](https://platform.claude.com/docs/en/agents-and-tools/mcp-tunnels/troubleshooting#setup-component-authentication-failures) if it errors.

        Retrieve your tunnel domain and export it for later steps:

        ```bash
        export TUNNEL_DOMAIN=$(sudo cat data/tunnel-domain)
        echo "$TUNNEL_DOMAIN"
        ```

        <Note>
          Workload Identity Federation tokens are short-lived (1 hour by default) and expire automatically; there is nothing to revoke after setup completes.
        </Note>
      </Step>

      <Step title="Write the proxy config">
        `tunnel_domain` is **required**: the [proxy](https://platform.claude.com/docs/en/agents-and-tools/mcp-tunnels/concepts#components) uses it to strip the domain suffix from incoming hostnames before looking up the subdomain in `routes`. `routes` is a flat map from subdomain to upstream URL, not a list.

        ```bash
        cat > config/mcp-proxy.yaml <<EOF
        listen_addr: ":8080"
        log_level: info
        shutdown_timeout: 30s
        tunnel_domain: ${TUNNEL_DOMAIN}
        tls:
          cert_file: /data/tls.crt
          key_file: /data/tls.key
        routes:
          echo: http://hello-mcp:9000
        EOF
        ```

        The `echo:` route targets the [sample MCP server](https://platform.claude.com/docs/en/agents-and-tools/mcp-tunnels/deploy-compose#optional-use-a-sample-mcp-server); replace it with (or add) your own routes. See the [proxy configuration](https://platform.claude.com/docs/en/agents-and-tools/mcp-tunnels/reference#proxy-configuration) reference for all available fields.
      </Step>

      <Step title="Start the deployment">
        ```bash
        export TUNNEL_TOKEN=$(sudo cat data/tunnel-token)
        docker compose up -d
        ```
      </Step>
    </Steps>
  </Tab>

  <Tab title="Without programmatic access">
    Use this flow if you didn’t turn on **Set up programmatic access**, or for local development and testing. There is no `setup` service.

    <Steps>
      <Step title="Get the tunnel token and domain from the Console">
        On the tunnel detail page, copy the **Domain** (it has the form `abcd1234.tunnel.anthropic.com`), then click the eye icon next to **Token** to fetch the tunnel token and use the copy icon to copy it.

        Set both as shell variables for the rest of the guide:

        ```bash
        export TUNNEL_DOMAIN=YOUR_TUNNEL_DOMAIN_HERE
        export TUNNEL_TOKEN='eyJ...'
        ```
      </Step>

      <Step title="Scaffold and generate certificates">
        ```bash
        mkdir -p mcp-tunnel/{data,config}
        cd mcp-tunnel
        ```

        The proxy listens on `:8080` over plain WebSocket; the [inner TLS](https://platform.claude.com/docs/en/agents-and-tools/mcp-tunnels/concepts#components) handshake occurs **inside** that WebSocket stream using these certificates. Anthropic verifies the inner handshake against the CA you register in the Console. The server certificate’s Subject Alternative Name (SAN) must include `*.<tunnel-domain>` as described in the [certificate requirements](https://platform.claude.com/docs/en/agents-and-tools/mcp-tunnels/reference#certificate-requirements).

        ```bash
        # Self-signed CA. Explicit extensions so it satisfies the certificate
        # requirements regardless of distro openssl.cnf defaults.
        openssl req -x509 -newkey rsa:2048 -nodes \
          -keyout data/ca.key -out data/ca.crt \
          -days 3650 -subj "/CN=mcp-tunnel-ca" \
          -addext "basicConstraints=critical,CA:TRUE" \
          -addext "keyUsage=critical,keyCertSign,cRLSign" \
          -addext "subjectKeyIdentifier=hash"

        # Extension file for the server certificate. Using -extfile (instead of
        # -copy_extensions, which is OpenSSL 3.0+ only) keeps this working on
        # OpenSSL 1.1.x.
        cat > data/tls.ext <<EOF
        subjectAltName = DNS:${TUNNEL_DOMAIN},DNS:*.${TUNNEL_DOMAIN}
        authorityKeyIdentifier = keyid,issuer
        extendedKeyUsage = serverAuth
        EOF

        # Server certificate signed by the CA
        openssl req -newkey rsa:2048 -nodes \
          -keyout data/tls.key -out /tmp/server.csr \
          -subj "/CN=${TUNNEL_DOMAIN}"
        openssl x509 -req -in /tmp/server.csr \
          -CA data/ca.crt -CAkey data/ca.key -CAcreateserial \
          -out data/tls.crt -days 90 \
          -extfile data/tls.ext

        # Allow the non-root proxy container (UID 65532) to read the key from
        # the bind mount. Without the world-read bit the container cannot open
        # a host-owned file.
        chmod 644 data/tls.key
        ```
      </Step>

      <Step title="Register the CA certificate in the Console">
        On the tunnel detail page, scroll to the **Certificates** section and click **Add certificate**. Upload `data/ca.crt` directly with **Choose file** (the modal window accepts `.pem`, `.crt`, and `.cer`), or paste its contents:

        ```bash
        cat data/ca.crt
        ```

        The **Needs certificate** badge next to the tunnel’s name goes away once a certificate is registered. See [Add a CA certificate](https://platform.claude.com/docs/en/agents-and-tools/mcp-tunnels/console#add-a-ca-certificate).
      </Step>

      <Step title="Write the proxy config">
        `tunnel_domain` is **required**: the proxy uses it to strip the domain suffix from incoming hostnames before looking up the subdomain in `routes`. `routes` is a flat map from subdomain to upstream URL, not a list.

        ```bash
        cat > config/mcp-proxy.yaml <<EOF
        listen_addr: ":8080"
        log_level: info
        tunnel_domain: ${TUNNEL_DOMAIN}
        tls:
          cert_file: /data/tls.crt
          key_file: /data/tls.key
        routes:
          echo: http://hello-mcp:9000
        EOF
        ```

        The `echo:` route targets the [sample MCP server](https://platform.claude.com/docs/en/agents-and-tools/mcp-tunnels/deploy-compose#optional-use-a-sample-mcp-server); replace it with (or add) your own routes. See the [proxy configuration](https://platform.claude.com/docs/en/agents-and-tools/mcp-tunnels/reference#proxy-configuration) reference for all available fields.
      </Step>

      <Step title="Write docker-compose.yaml">
        The `network_mode: "service:mcp-proxy"` setting places [cloudflared](https://platform.claude.com/docs/en/agents-and-tools/mcp-tunnels/concepts#components) in the proxy’s network namespace so that `localhost:8080` inside the cloudflared container reaches the proxy. The `--url http://localhost:8080` flag gives cloudflared its forwarding target; without that flag, cloudflared has no route for incoming requests and returns a 503.

        ```bash
        cat > docker-compose.yaml <<'EOF'
        services:
          cloudflared:
            image: cloudflare/cloudflared@sha256:0e56c13c7058fcef9c4f0e7d83372f82330548dbf8f8b366f3d8b506526d93b2
            # --url is required: no ingress rules are pushed in the manual flow,
            # so without it cloudflared 503s every request.
            command: tunnel --no-autoupdate run --url http://localhost:8080
            environment:
              - TUNNEL_TOKEN
            # Share the proxy's netns so localhost:8080 reaches it.
            network_mode: "service:mcp-proxy"
            restart: unless-stopped
            user: "65532:65532"
            read_only: true
            security_opt:
              - no-new-privileges:true
            cap_drop:
              - ALL
            stop_grace_period: 30s
            logging:
              options:
                max-size: "10m"
                max-file: "3"

          mcp-proxy:
            image: us-docker.pkg.dev/anthropic-public-registry/images/mcp-proxy@sha256:d243d30642d39857a0579e465cb3b9bf3ae7c1141e83143bb6856777a31467a5
            volumes:
              - ./config/mcp-proxy.yaml:/etc/mcp-gateway/config.yaml:ro
              - ./data:/data:ro
            restart: unless-stopped
            user: "65532:65532"
            read_only: true
            security_opt:
              - no-new-privileges:true
            cap_drop:
              - ALL
            stop_grace_period: 30s
            logging:
              options:
                max-size: "10m"
                max-file: "3"
        EOF
        ```

        If you’re using the [sample MCP server](https://platform.claude.com/docs/en/agents-and-tools/mcp-tunnels/deploy-compose#optional-use-a-sample-mcp-server), append it as a service:

        ```bash
        cat >> docker-compose.yaml <<'EOF'

          hello-mcp:
            image: python:3.13-slim
            working_dir: /app
            volumes:
              - ./hello_server.py:/app/hello_server.py:ro
            command: sh -c "pip install --quiet mcp && python hello_server.py"
            restart: unless-stopped
        EOF
        ```
      </Step>

      <Step title="Start the deployment">
        ```bash
        docker compose up -d
        ```
      </Step>
    </Steps>
  </Tab>
</Tabs>

The compose file reads `TUNNEL_TOKEN` from the host environment with no default, so you must repeat the export in every fresh shell and after a reboot.

For a multi-VM deployment, copy the `mcp-tunnel/` directory to each host, set `TUNNEL_TOKEN`, and run `docker compose up -d`. In the programmatic flow `TUNNEL_TOKEN` is `$(sudo cat data/tunnel-token)`; in the manual flow it’s the value you copied from the Console. The same tunnel token and certificates work across all replicas.

## Verify the deployment

Verify end to end by calling an [upstream MCP server](https://platform.claude.com/docs/en/agents-and-tools/mcp-tunnels/concepts#components) from Anthropic’s side: see [Use the tunneled MCP servers](https://platform.claude.com/docs/en/agents-and-tools/mcp-tunnels/claude-platform/overview#use-the-tunneled-mcp-servers). With the [sample MCP server](https://platform.claude.com/docs/en/agents-and-tools/mcp-tunnels/deploy-compose#optional-use-a-sample-mcp-server), the routed URL is `https://echo.<your-tunnel-domain>/mcp`. If verification fails, see [Troubleshooting](https://platform.claude.com/docs/en/agents-and-tools/mcp-tunnels/troubleshooting).

## Upgrades

Run the commands in this section from inside the `mcp-tunnel/` deployment directory.

### Rotate the tunnel token

With programmatic access, increment `--token-version` in the `setup` service command, set the Workload Identity Federation identifiers, mint a fresh OIDC JWT, and re-run the setup component:

```bash
# Edit docker-compose.yaml: increment the integer in the setup service's
# --token-version argument (for example, --token-version=1 to
# --token-version=2). The setup binary refuses to rotate when the value
# hasn't changed.

# export TUNNEL_ID=tnl_...   # set only if you set it during install
export ANTHROPIC_FEDERATION_RULE_ID=fdrl_...
export ANTHROPIC_ORGANIZATION_ID=00000000-0000-0000-0000-000000000000
# export ANTHROPIC_WORKSPACE_ID=wrkspc_...   # if your rule is workspace-scoped
# Re-mint ANTHROPIC_IDENTITY_TOKEN as described in the WIF provider guide for
# your environment (it will have expired since install).
export ANTHROPIC_IDENTITY_TOKEN=...

docker compose run --rm setup

export TUNNEL_TOKEN=$(sudo cat data/tunnel-token)
docker compose up -d cloudflared
```

The `--token-version` argument is edited in `docker-compose.yaml` rather than passed on the command line so the new value persists for future runs of the setup component. The setup component authenticates with Workload Identity Federation; there is no API token to revoke.

Without programmatic access, click **Rotate token** on the tunnel detail page in the Console, then update the `TUNNEL_TOKEN` environment variable on each host and restart cloudflared (`docker compose up -d cloudflared`).

<Warning>
  Clicking **Rotate token** invalidates the current token immediately. Between that moment and updating `TUNNEL_TOKEN` on every host and restarting cloudflared, any host whose cloudflared restarts (crash, host reboot) cannot reconnect. Update each host promptly after rotating.
</Warning>

### Certificate renewal

You’re responsible for monitoring expiry and renewing the server certificate before it expires.

With programmatic access:

```bash
docker compose run --rm setup renew-cert --output=dir:/data
```

The CLI arguments replace the `setup` service’s `command` (the `init` arguments) but keep its `entrypoint`, so this runs `/setup renew-cert --output=dir:/data`.

<Tip>
  Pass `--renew-before=720h` to make the command a no-op when more than 30 days of validity remain. This makes it safe to run on a fixed schedule.
</Tip>

Without programmatic access, sign a new server certificate with your existing CA (the CA registered in the Console doesn’t change) and replace `data/tls.crt`. Set `TUNNEL_DOMAIN` first if you’re running this from a fresh shell.

```bash
export TUNNEL_DOMAIN=YOUR_TUNNEL_DOMAIN_HERE
openssl req -new -key data/tls.key -out /tmp/server.csr \
  -subj "/CN=${TUNNEL_DOMAIN}"
openssl x509 -req -in /tmp/server.csr \
  -CA data/ca.crt -CAkey data/ca.key -CAcreateserial \
  -out data/tls.crt -days 90 \
  -extfile data/tls.ext
```

In either flow the proxy polls `tls.cert_file` and reloads it automatically, so no restart is required.

## Next steps

<CardGroup cols={2}>
  <Card title="Use the tunneled MCP servers" icon="link" href="https://platform.claude.com/docs/en/agents-and-tools/mcp-tunnels/claude-platform/overview#use-the-tunneled-mcp-servers">
    Attach an upstream MCP server to a Managed Agent or the Messages API.
  </Card>

  <Card title="Security" icon="lock" href="https://platform.claude.com/docs/en/agents-and-tools/mcp-tunnels/security">
    Hardening guidance, credential rotation, and breach response.
  </Card>

  <Card title="Troubleshooting" icon="wrench" href="https://platform.claude.com/docs/en/agents-and-tools/mcp-tunnels/troubleshooting">
    Diagnose connectivity, TLS, and routing issues.
  </Card>
</CardGroup>