---
title: Deploy MCP tunnels for Claude Platform with Helm
url: https://platform.claude.com/docs/en/agents-and-tools/mcp-tunnels/deploy-helm
description: Install the tunnel stack on a Kubernetes cluster using the Anthropic Helm chart.
---

<Note>
  MCP tunnels on Claude Platform are in research preview. [Request access](https://claude.com/form/mcp-tunnels) to try them. For Claude Enterprise, see [MCP tunnels in Claude Enterprise](https://platform.claude.com/docs/en/agents-and-tools/mcp-tunnels/claude-enterprise/overview).
</Note>

The Anthropic Helm chart installs the [tunnel stack](https://platform.claude.com/docs/en/agents-and-tools/mcp-tunnels/concepts#components) as a single Deployment and attaches it to your tunnel: one the chart’s setup hook creates for you, or an existing tunnel you created in the [Claude Console](https://platform.claude.com/docs/en/agents-and-tools/mcp-tunnels/console#create-a-tunnel).

## Before you start

You need:

* **A tunnel.** With programmatic access, the chart’s setup hook creates one for you when you don’t supply a tunnel ID; to attach to an existing tunnel instead, [create it in the Console](https://platform.claude.com/docs/en/agents-and-tools/mcp-tunnels/console#create-a-tunnel) and record the tunnel ID (`tnl_...`). Manual provisioning always starts from a Console-created tunnel; you also need its tunnel token and tunnel domain.

* **A way for the chart to authenticate to the Tunnels API.**

  * **[Programmatic access](https://platform.claude.com/docs/en/agents-and-tools/mcp-tunnels/concepts#credential-provisioning) (recommended).** The [setup component](https://platform.claude.com/docs/en/agents-and-tools/mcp-tunnels/concepts#components) authenticates through Workload Identity Federation, fetches the tunnel token, generates a CA, registers it with Anthropic, and stores everything in a Secret. You need a federation rule scoped to `workspace:manage_tunnels`.
  * **[Manual](https://platform.claude.com/docs/en/agents-and-tools/mcp-tunnels/concepts#credential-provisioning).** Skip programmatic access. You’ll [get the tunnel token from the Console](https://platform.claude.com/docs/en/agents-and-tools/mcp-tunnels/console#get-the-connection-details), generate a CA and server certificate yourself, [register the CA in the Console](https://platform.claude.com/docs/en/agents-and-tools/mcp-tunnels/console#add-a-ca-certificate), and supply the credentials to the cluster as Secrets.

* **A Kubernetes cluster** you can deploy to with `helm` and `kubectl`. The **Without programmatic access** tab also uses `openssl` (1.1.1 or later).

* **Outbound network connectivity** from the cluster to `api.anthropic.com` (443 TCP) and the [tunnel edge](https://platform.claude.com/docs/en/agents-and-tools/mcp-tunnels/concepts#components) (7844 TCP and UDP). See the full [network requirements](https://platform.claude.com/docs/en/agents-and-tools/mcp-tunnels/claude-platform/overview#network-requirements).

* **One or more MCP servers** running and reachable from the cluster on the addresses you’ll configure under `gateway.config.routes`. If you don’t have one yet, [use the sample server](https://platform.claude.com/docs/en/agents-and-tools/mcp-tunnels/deploy-helm#optional-use-a-sample-mcp-server).

## Optional: Use a sample MCP server

If you don’t have an MCP server available for testing, use this minimal one:

```bash
kubectl create namespace mcp-tunnel --dry-run=client -o yaml | kubectl apply -f -
kubectl -n mcp-tunnel apply -f - <<'EOF'
apiVersion: v1
kind: ConfigMap
metadata:
  name: hello-mcp-src
data:
  hello_server.py: |
    from mcp.server import MCPServer

    mcp = MCPServer("hello-server")


    @mcp.tool()
    def hello(name: str = "world") -> str:
        """Say hello to someone."""
        return f"Hello, {name}!"


    if __name__ == "__main__":
        mcp.run(transport="streamable-http", host="0.0.0.0", port=9000, stateless_http=True)
---
apiVersion: apps/v1
kind: Deployment
metadata:
  name: hello-mcp
spec:
  replicas: 1
  selector:
    matchLabels: { app: hello-mcp }
  template:
    metadata:
      labels: { app: hello-mcp }
    spec:
      containers:
        - name: hello-mcp
          image: python:3.13-slim
          command: ["sh", "-c", "pip install --quiet mcp && python /app/hello_server.py"]
          volumeMounts:
            - { name: src, mountPath: /app }
          ports:
            - { containerPort: 9000 }
      volumes:
        - name: src
          configMap: { name: hello-mcp-src }
---
apiVersion: v1
kind: Service
metadata:
  name: hello-mcp
spec:
  selector: { app: hello-mcp }
  ports:
    - { port: 9000, targetPort: 9000 }
EOF
```

The Install steps that follow note where to add the corresponding route.

## Install

<Tabs>
  <Tab title="With programmatic access">
    The setup component exchanges the cluster’s projected ServiceAccount token through your federation rule, fetches the tunnel token, generates a CA and server certificate, and registers the CA with Anthropic. A daily CronJob renews the server certificate as needed, so you don’t handle any secrets by hand.

    <Steps>
      <Step title="Set up Workload Identity Federation for the cluster">
        Follow [Use WIF with Kubernetes](https://platform.claude.com/docs/en/manage-claude/wif-providers/kubernetes) to register your cluster’s OIDC issuer and create a federation rule. The setup component runs under its own ServiceAccount in the release namespace; the exact name follows Helm’s `fullname` convention, so for any release name other than `mcp-tunnel`, run `helm template <release> ... | grep -A2 'kind: ServiceAccount'` to confirm it before creating the rule. The rest of this guide assumes release name `mcp-tunnel` in namespace `mcp-tunnel`, where the ServiceAccount is `mcp-tunnel-setup`.

        | Field | Value |
        | ----- | ----- |
        | Subject | `system:serviceaccount:mcp-tunnel:mcp-tunnel-setup` |
        | Audience | `api.anthropic.com` (the chart’s default; no scheme) |
        | Scope | `workspace:manage_tunnels` |

        <Note>
          The chart’s default audience is `api.anthropic.com` with no scheme, but the Console’s federation-rule form suggests `https://api.anthropic.com`. The two must match byte-for-byte or authentication fails. Either set the rule’s audience to `api.anthropic.com`, or set `api.wif.audience` in `values.yaml` to `https://api.anthropic.com`.
        </Note>

        If the tunnel is in a workspace other than the organization’s default, also [add the rule’s service account to that workspace](https://platform.claude.com/docs/en/manage-claude/workspaces#role-inheritance) (the Tunnels API authorizes against the service account’s workspace memberships).

        Note the rule’s ID (`fdrl_...`); you’ll set it as `api.wif.federationRuleId`.

        <Note>
          The daily certificate-renewal CronJob uses a separate ServiceAccount (also derived from the Helm `fullname`) but does not call the Tunnels API; it renews the certificate locally and only needs Kubernetes RBAC, which the chart grants. The federation rule does not need to cover it.
        </Note>
      </Step>

      <Step title="Fetch the default values">
        ```bash
        helm show values \
          oci://us-docker.pkg.dev/anthropic-public-registry/charts/mcp-tunnel \
          --version 2.1.0 > values.yaml
        ```
      </Step>

      <Step title="Configure tunnel attachment and routes">
        Edit `values.yaml` and set the `api.wif.*` keys with the federation rule ID and organization ID, plus a `routes` entry for each [upstream MCP server](https://platform.claude.com/docs/en/agents-and-tools/mcp-tunnels/concepts#components):

        ```yaml values.yaml
        api:
          wif:
            federationRuleId: "fdrl_..."
            organizationId: "00000000-0000-0000-0000-000000000000"
            # Set when the tunnel is in a non-default workspace and the
            # rule's service account is a member of that workspace.
            # workspaceId: "wrkspc_..."

        tunnel:
          # Leave empty to have the setup hook create a tunnel during install.
          # Set to attach to an existing tunnel from the Console.
          id: ""
          # Increment to rotate the tunnel token on the next upgrade.
          # See the "Rotate the tunnel token" section.
          tokenVersion: "1"

        gateway:
          config:
            routes:
              docs: http://docs-mcp.internal:8080
              search: http://search-mcp.internal:8080
        ```

        With these routes, Claude reaches the servers at `docs.<your-tunnel-domain>` and `search.<your-tunnel-domain>`. Some managed Kubernetes distributions allocate the Service CIDR outside the standard private ranges; if your routes target in-cluster Services, add `gateway.config.upstream.allowed_ips` here as described in [Upstream IP validation](https://platform.claude.com/docs/en/agents-and-tools/mcp-tunnels/troubleshooting#upstream-ip-validation).

        <Note>
          If you’re using the [sample MCP server](https://platform.claude.com/docs/en/agents-and-tools/mcp-tunnels/deploy-helm#optional-use-a-sample-mcp-server), set `routes` to `echo: http://hello-mcp:9000` instead.
        </Note>
      </Step>

      <Step title="Review the rendered manifests">
        Render the chart and review the output according to your organization’s vetting practices:

        ```bash
        helm template mcp-tunnel \
          oci://us-docker.pkg.dev/anthropic-public-registry/charts/mcp-tunnel \
          --version 2.1.0 \
          -n mcp-tunnel \
          -f values.yaml > rendered.yaml
        ```
      </Step>

      <Step title="Install">
        ```bash
        helm install mcp-tunnel \
          oci://us-docker.pkg.dev/anthropic-public-registry/charts/mcp-tunnel \
          --version 2.1.0 \
          --namespace mcp-tunnel --create-namespace \
          -f values.yaml
        ```

        The setup component runs as a Helm pre-install hook Job, so `helm install` blocks until it completes. On success Helm deletes the Job automatically. If `helm install` fails with a hook error, see [Setup component authentication failures](https://platform.claude.com/docs/en/agents-and-tools/mcp-tunnels/troubleshooting#setup-component-authentication-failures).

        When `tunnel.id` is empty, the setup component creates the tunnel in the workspace your federation rule targets (the organization’s default workspace unless you set `api.wif.workspaceId`) and stores its ID and domain in the `mcp-tunnel` Secret. Find the domain you’ll need for [verification](https://platform.claude.com/docs/en/agents-and-tools/mcp-tunnels/deploy-helm#verify-the-deployment) on the tunnel’s detail page, which you open from the [MCP tunnels](https://platform.claude.com/workspaces/default/resources/mcp-tunnels) page (`platform.claude.com/workspaces/default/resources/mcp-tunnels`) in the Console. In the workspace picker in the sidebar, select the workspace that holds the tunnel. You can also read the domain from the Secret:

        ```bash
        kubectl -n mcp-tunnel get secret mcp-tunnel \
          -o jsonpath='{.data.tunnel-domain}' | base64 -d
        ```

        Re-running the setup component (during [upgrades](https://platform.claude.com/docs/en/agents-and-tools/mcp-tunnels/deploy-helm#upgrades) or [token rotation](https://platform.claude.com/docs/en/agents-and-tools/mcp-tunnels/deploy-helm#rotate-the-tunnel-token)) reuses the tunnel ID stored in this Secret; it never creates a second tunnel.

        <Warning>
          The `api.wif.*` values are identifiers, not secrets, so storing them in Helm release-history Secrets is not a risk. The sensitive data at rest is the `mcp-tunnel` Secret the setup component creates, which holds the tunnel token and TLS private keys. Apply your organization’s standard practices for protecting Kubernetes Secrets to this namespace.
        </Warning>
      </Step>
    </Steps>
  </Tab>

  <Tab title="Without programmatic access">
    In this mode (`setup.enabled: false`) the chart makes no API calls; the setup component does not run and there is no cert-renew CronJob. Use this path if you’d rather not set up Workload Identity Federation.

    <Steps>
      <Step title="Get the tunnel token and domain">
        [Create the tunnel](https://platform.claude.com/docs/en/agents-and-tools/mcp-tunnels/console#create-a-tunnel) and [get the tunnel token from the Console](https://platform.claude.com/docs/en/agents-and-tools/mcp-tunnels/console#get-the-connection-details).

        <Note>
          Record the tunnel domain from the detail page. You’ll set it as `gateway.config.tunnel_domain`.
        </Note>
      </Step>

      <Step title="Generate a CA and server certificate">
        The proxy listens on plain WebSocket, with [inner TLS](https://platform.claude.com/docs/en/agents-and-tools/mcp-tunnels/concepts#components) carried inside that stream using the certificate you generate here. The server certificate’s SAN must include `*.<tunnel-domain>` as described in the [certificate requirements](https://platform.claude.com/docs/en/agents-and-tools/mcp-tunnels/reference#certificate-requirements).

        ```bash
        export TUNNEL_DOMAIN=YOUR_TUNNEL_DOMAIN_HERE
        mkdir -p mcp-tunnel/data
        cd mcp-tunnel

        # Self-signed CA. Explicit extensions so it satisfies the certificate
        # requirements regardless of distro openssl.cnf defaults.
        openssl req -x509 -newkey rsa:2048 -nodes \
          -keyout data/ca.key -out data/ca.crt \
          -days 3650 -subj "/CN=mcp-tunnel-ca" \
          -addext "basicConstraints=critical,CA:TRUE" \
          -addext "keyUsage=critical,keyCertSign,cRLSign" \
          -addext "subjectKeyIdentifier=hash"

        # Extension file for the server certificate. Using -extfile (instead of
        # -copy_extensions, which is OpenSSL 3.0+ only) keeps this working on
        # OpenSSL 1.1.x.
        cat > data/tls.ext <<EOF
        subjectAltName = DNS:${TUNNEL_DOMAIN},DNS:*.${TUNNEL_DOMAIN}
        authorityKeyIdentifier = keyid,issuer
        extendedKeyUsage = serverAuth
        EOF

        # Server certificate signed by the CA
        openssl req -newkey rsa:2048 -nodes \
          -keyout data/tls.key -out /tmp/server.csr \
          -subj "/CN=${TUNNEL_DOMAIN}"
        openssl x509 -req -in /tmp/server.csr \
          -CA data/ca.crt -CAkey data/ca.key -CAcreateserial \
          -out data/tls.crt -days 90 \
          -extfile data/tls.ext
        ```

        [Register `data/ca.crt` in the Console](https://platform.claude.com/docs/en/agents-and-tools/mcp-tunnels/console#add-a-ca-certificate). Keep `data/ca.key` somewhere durable and secure; you’ll need it to sign a fresh server certificate at renewal time.
      </Step>

      <Step title="Create the two Secrets">
        The chart reads specific keys; the Secret names are configurable but the keys are not. The following namespace-creation command is a no-op if the namespace already exists (for example, from the [sample MCP server](https://platform.claude.com/docs/en/agents-and-tools/mcp-tunnels/deploy-helm#optional-use-a-sample-mcp-server) step).

        ```bash
        kubectl create namespace mcp-tunnel --dry-run=client -o yaml | kubectl apply -f -
        kubectl -n mcp-tunnel create secret generic mcp-tunnel-token \
          --from-literal=tunnel-token='eyJ...'
        kubectl -n mcp-tunnel create secret generic mcp-tunnel-cert \
          --from-file=tls.crt=data/tls.crt \
          --from-file=tls.key=data/tls.key
        ```
      </Step>

      <Step title="Fetch the default values">
        ```bash
        helm show values \
          oci://us-docker.pkg.dev/anthropic-public-registry/charts/mcp-tunnel \
          --version 2.1.0 > values.yaml
        ```
      </Step>

      <Step title="Configure values for manual provisioning">
        Edit `values.yaml` and set the following keys:

        ```yaml values.yaml
        setup:
          enabled: false

        external:
          tunnelTokenSecretName: mcp-tunnel-token   # must contain key: tunnel-token
          serverCertSecretName: mcp-tunnel-cert     # must contain keys: tls.crt, tls.key

        gateway:
          config:
            # Required when setup.enabled is false. Replace the placeholder with
            # the $TUNNEL_DOMAIN value you exported earlier. When setup.enabled
            # is true the chart injects this from the Secret as a -tunnel-domain
            # flag instead.
            tunnel_domain: YOUR_TUNNEL_DOMAIN_HERE
            routes:
              docs: http://docs-mcp.internal:8080
              search: http://search-mcp.internal:8080
        ```

        Some managed Kubernetes distributions allocate the Service CIDR outside the standard private ranges; if your routes target in-cluster Services, add `gateway.config.upstream.allowed_ips` here as described in [Upstream IP validation](https://platform.claude.com/docs/en/agents-and-tools/mcp-tunnels/troubleshooting#upstream-ip-validation).

        <Note>
          If you’re using the [sample MCP server](https://platform.claude.com/docs/en/agents-and-tools/mcp-tunnels/deploy-helm#optional-use-a-sample-mcp-server), set `routes` to `echo: http://hello-mcp:9000` instead.
        </Note>
      </Step>

      <Step title="Review the rendered manifests">
        ```bash
        helm template mcp-tunnel \
          oci://us-docker.pkg.dev/anthropic-public-registry/charts/mcp-tunnel \
          --version 2.1.0 \
          -n mcp-tunnel \
          -f values.yaml > rendered.yaml
        ```
      </Step>

      <Step title="Install">
        ```bash
        helm install mcp-tunnel \
          oci://us-docker.pkg.dev/anthropic-public-registry/charts/mcp-tunnel \
          --version 2.1.0 \
          --namespace mcp-tunnel --create-namespace \
          -f values.yaml
        ```
      </Step>
    </Steps>
  </Tab>
</Tabs>

## Verify the deployment

Verify end to end from Anthropic’s side: use `https://<route>.<your-tunnel-domain>/<path>` in a Managed Agent session or a Messages API request, where `<route>` is a key from `gateway.config.routes` and `<path>` is whatever the upstream MCP server serves at. With the [sample MCP server](https://platform.claude.com/docs/en/agents-and-tools/mcp-tunnels/deploy-helm#optional-use-a-sample-mcp-server), that’s `https://echo.<your-tunnel-domain>/mcp`. See [Use the tunneled MCP servers](https://platform.claude.com/docs/en/agents-and-tools/mcp-tunnels/claude-platform/overview#use-the-tunneled-mcp-servers) for the request shapes.

If that fails, check the pod logs (`kubectl -n mcp-tunnel logs deploy/mcp-tunnel -c mcp-proxy` and `-c cloudflared`) and consult [Troubleshooting](https://platform.claude.com/docs/en/agents-and-tools/mcp-tunnels/troubleshooting).

## Optional configuration

### Restrict egress with NetworkPolicy

Ingress to the proxy pod is denied by default (`networkPolicy.ingress.enabled: true`). To additionally restrict pod egress, set `networkPolicy.egress.enabled: true` and populate `networkPolicy.egress.mcpServers` with pod label selectors or CIDR ranges that cover your upstream MCP servers. Egress from cloudflared to the tunnel edge is allowed separately through `networkPolicy.egress.cloudflaredEgressCIDRs`.

### Tune the proxy

Fields under `gateway.config.*` pass through to the proxy configuration file. Common adjustments include `upstream.allowed_ips`, `log_level`, and `upstream.tls`. See the [proxy configuration](https://platform.claude.com/docs/en/agents-and-tools/mcp-tunnels/reference#proxy-configuration) reference for the full field list. The chart always sets `listen_addr`, `tls.cert_file`, and `tls.key_file`; setting them in `gateway.config` has no effect.

### Supply your own OIDC token

By default the chart projects a Kubernetes ServiceAccount token for the setup component. To use a token from a different identity provider (such as [SPIFFE](https://platform.claude.com/docs/en/manage-claude/wif-providers/spiffe), Vault, or a cloud-SDK sidecar), mount it with `setup.extraVolumes` and `setup.extraVolumeMounts`. Then point `api.wif.tokenFile` at the mount path. The chart sets `ANTHROPIC_IDENTITY_TOKEN_FILE` to that path, and the setup component reads the token from there.

## Upgrades

Always pass `--version` to `helm upgrade` so you don’t pull a newer chart unexpectedly.

### Upgrade from chart 1.x

Chart 2.0.0 moves the tunnel ID from `api.wif.tunnelId` to `tunnel.id`. Before upgrading, edit your `values.yaml`: move the `tnl_...` value to `tunnel.id` and remove `api.wif.tunnelId`. Leaving `tunnel.id` unset is safe (the setup component reuses the tunnel ID already stored in the `mcp-tunnel` Secret on re-run), but the explicit move keeps your `values.yaml` accurate. Also update your federation rule’s scope from `org:manage_tunnels` to `workspace:manage_tunnels` in the Console.

### Change configuration

For routine changes such as routes, replica count, or NetworkPolicy:

```bash
helm upgrade mcp-tunnel \
  oci://us-docker.pkg.dev/anthropic-public-registry/charts/mcp-tunnel \
  --version 2.1.0 \
  -n mcp-tunnel \
  -f values.yaml
```

<Warning>
  Maintain a complete `values.yaml` rather than relying on `--reuse-values`. Helm’s deep-merge behavior can silently fail to remove deleted routes.
</Warning>

### Rotate the tunnel token

With programmatic access, increment `tunnel.tokenVersion` in `values.yaml` and upgrade with `--set setup.force=true`. The setup component only re-runs on upgrades when forced:

```bash
helm upgrade mcp-tunnel \
  oci://us-docker.pkg.dev/anthropic-public-registry/charts/mcp-tunnel \
  --version 2.1.0 \
  -n mcp-tunnel \
  -f values.yaml \
  --set setup.force=true
```

The setup component authenticates with Workload Identity Federation; there is no API token to revoke.

Without programmatic access, click **Rotate token** on the tunnel detail page in the Console, then update the `mcp-tunnel-token` Secret:

```bash
kubectl -n mcp-tunnel create secret generic mcp-tunnel-token \
  --from-literal=tunnel-token='eyJ...' --dry-run=client -o yaml | kubectl apply -f -
kubectl -n mcp-tunnel rollout restart deploy/mcp-tunnel
```

<Warning>
  Clicking **Rotate token** invalidates the current token immediately. Until the Secret is updated and the rollout completes, any pod that restarts with the old token (eviction, node drain, OOM) cannot reconnect. Update the Secret promptly after rotating; for stricter availability requirements, use programmatic access so the chart handles the rotation atomically.
</Warning>

### Certificate renewal

The chart provides automation, but you remain responsible for monitoring expiry and confirming renewal completes.

With programmatic access, certificate renewal is automatic. The chart deploys a CronJob (named after the Helm `fullname`, suffixed `-cert-renew`) that runs `setup renew-cert` daily (at `serverCert.cronSchedule`, default `0 0 * * *` UTC). The job is a no-op unless the certificate is within `serverCert.renewBefore` of expiry (default 30 days). Renewal is local: the job signs a fresh certificate with the CA already stored in the Secret, makes no API calls, and only needs the Kubernetes RBAC the chart grants. The proxy hot-reloads the certificate from the Secret mount, so no Deployment restart is needed.

Without programmatic access there is no CronJob. From inside the `mcp-tunnel/` directory you kept after install, sign a fresh server certificate with the existing CA (do not regenerate the CA):

```bash
export TUNNEL_DOMAIN=YOUR_TUNNEL_DOMAIN_HERE
openssl req -new -key data/tls.key -out /tmp/server.csr \
  -subj "/CN=${TUNNEL_DOMAIN}"
openssl x509 -req -in /tmp/server.csr \
  -CA data/ca.crt -CAkey data/ca.key -CAcreateserial \
  -out data/tls.crt -days 90 -extfile data/tls.ext

kubectl -n mcp-tunnel create secret generic mcp-tunnel-cert \
  --from-file=tls.crt=data/tls.crt --from-file=tls.key=data/tls.key \
  --dry-run=client -o yaml | kubectl apply -f -
```

The proxy hot-reloads the certificate from the Secret mount.

## Next steps

<CardGroup cols={2}>
  <Card title="Use the tunneled MCP servers" icon="link" href="https://platform.claude.com/docs/en/agents-and-tools/mcp-tunnels/claude-platform/overview#use-the-tunneled-mcp-servers">
    Attach an upstream MCP server to a Managed Agent or the Messages API.
  </Card>

  <Card title="Security" icon="lock" href="https://platform.claude.com/docs/en/agents-and-tools/mcp-tunnels/security">
    Hardening guidance, credential rotation, and breach response.
  </Card>

  <Card title="Troubleshooting" icon="wrench" href="https://platform.claude.com/docs/en/agents-and-tools/mcp-tunnels/troubleshooting">
    Diagnose connectivity, TLS, and routing issues.
  </Card>
</CardGroup>