---
title: Manage MCP tunnels on Claude Platform
url: https://platform.claude.com/docs/en/agents-and-tools/mcp-tunnels/console
description: Create tunnels, register CA certificates, retrieve the tunnel token, and attach tunneled MCP servers to agents from the Claude Console.
---

<Note>
  MCP tunnels on Claude Platform are in research preview. [Request access](https://claude.com/form/mcp-tunnels) to try them. For Claude Enterprise, see [MCP tunnels in Claude Enterprise](https://platform.claude.com/docs/en/agents-and-tools/mcp-tunnels/claude-enterprise/overview).
</Note>

This page covers the Console side of an MCP tunnels deployment: creating a tunnel, registering your CA certificate, retrieving the tunnel token, and attaching the [upstream MCP servers](https://platform.claude.com/docs/en/agents-and-tools/mcp-tunnels/concepts#components) to an agent. [Deploy MCP tunnels with Helm](https://platform.claude.com/docs/en/agents-and-tools/mcp-tunnels/deploy-helm) and [Deploy MCP tunnels with Docker Compose](https://platform.claude.com/docs/en/agents-and-tools/mcp-tunnels/deploy-compose) cover running the [tunnel stack](https://platform.claude.com/docs/en/agents-and-tools/mcp-tunnels/concepts#components) inside your network.

## Prerequisites

* **One or more MCP servers** running in your private network. The tunnel routes traffic to them; it does not host them. See [Remote MCP servers](https://platform.claude.com/docs/en/agents-and-tools/remote-mcp-servers) for examples you can deploy.

* **The admin role in your organization**, so you can create and archive tunnels, rotate the token, and manage certificates. With the developer role, you can view the **MCP tunnels** page and tunnel details, but not change them.

* **A way for your stack to authenticate to the Tunnels API.** Choose one:

  * **[Programmatic access](https://platform.claude.com/docs/en/agents-and-tools/mcp-tunnels/concepts#credential-provisioning) (recommended).** Set up [Workload Identity Federation](https://platform.claude.com/docs/en/manage-claude/workload-identity-federation) during tunnel creation so your stack mints short-lived API tokens from your identity provider, fetches the tunnel token, and generates and registers a CA certificate automatically. Requires permission to manage federation rules, a registered OIDC issuer, and a federation rule with the `workspace:manage_tunnels` scope.
  * **[Manual](https://platform.claude.com/docs/en/agents-and-tools/mcp-tunnels/concepts#credential-provisioning).** Skip programmatic access. After creating the tunnel, [get the tunnel token](https://platform.claude.com/docs/en/agents-and-tools/mcp-tunnels/console#get-the-connection-details), generate and [register a CA certificate](https://platform.claude.com/docs/en/agents-and-tools/mcp-tunnels/console#add-a-ca-certificate) yourself, and supply the token and your server certificate to your tunnel stack as secrets.

## Create a tunnel

<Steps>
  <Step title="Open the MCP tunnels page">
    In the Claude Console, go to the [MCP tunnels](https://platform.claude.com/workspaces/default/resources/mcp-tunnels) page (`platform.claude.com/workspaces/default/resources/mcp-tunnels`). Tunnels are workspace-scoped; the new tunnel belongs to the workspace currently selected in the Console. Select the workspace you want in the workspace picker in the sidebar.
  </Step>

  <Step title="Name the tunnel">
    Click **New tunnel** and enter a name in the **Create tunnel** dialog box. The name is required and identifies the tunnel in the list, on the detail page, and in the agent MCP server picker. A domain of the form `abcd1234.tunnel.anthropic.com` is assigned automatically.
  </Step>

  <Step title="Optionally set up programmatic access">
    If your role can manage federation rules, a **Set up programmatic access** toggle appears (off by default). If not, the Console shows a notice in its place and your tunnel stack uses the manual flow instead. The rest of the create flow is the same either way.

    Programmatic access relies on [Workload Identity Federation](https://platform.claude.com/docs/en/manage-claude/workload-identity-federation); read that page first if federation issuers, rules, and service accounts are unfamiliar. To turn the toggle on you need:

    1. **A registered OIDC issuer** for the identity provider your stack presents tokens from (such as a Kubernetes cluster, AWS IAM, Google Cloud, or GitHub Actions). Register one on the **Issuers** tab of the [Workload identity](https://platform.claude.com/keys/workload-identity) page (`platform.claude.com/keys/workload-identity`) in the Claude Console if your organization doesn’t have one.
    2. **A federation rule with the `workspace:manage_tunnels` scope.** Turning on the toggle reveals a **Federation rule** picker. Select an existing rule with that scope, or click **Create federation rule** to create one inline.
    3. **The rule’s service account added to this workspace.** The Tunnels API authorizes against the service account’s workspace memberships. If you’re creating the tunnel in a workspace other than the organization’s default, [add the service account to that workspace](https://platform.claude.com/docs/en/manage-claude/workspaces#role-inheritance) and pass the workspace ID at deploy time (`api.wif.workspaceId` for Helm, `ANTHROPIC_WORKSPACE_ID` for Compose).

    Skipping this step is fully supported; both deploy guides have a **Without programmatic access** tab.
  </Step>

  <Step title="Create the tunnel">
    Click **Create tunnel**. The Console provisions the tunnel and opens the detail page.
  </Step>

  <Step title="Record the deployment identifiers">
    Both deploy paths need:

    * The **tunnel ID** (`tnl_...`), shown on the tunnel detail page.
    * The **tunnel domain** (`abcd1234.tunnel.anthropic.com`), shown on the tunnel detail page. Used as the proxy’s `tunnel_domain` and in the server certificate’s SAN.

    What else you need depends on the [credential-provisioning mode](https://platform.claude.com/docs/en/agents-and-tools/mcp-tunnels/concepts#credential-provisioning):

    | With programmatic access | Without programmatic access |
    | ----- | ----- |
    | The **federation rule ID** (`fdrl_...`) of the rule you selected. The rule is org-level, not stored on the tunnel; find it on the **Rules** tab of the [Workload identity](https://platform.claude.com/keys/workload-identity?tab=rules) page (`platform.claude.com/keys/workload-identity?tab=rules`) in the Claude Console. | The **tunnel token**, revealed with the eye icon next to **Token** on the detail page. Treat it as a secret. See [Get the connection details](https://platform.claude.com/docs/en/agents-and-tools/mcp-tunnels/console#get-the-connection-details). |
    | The **organization ID** (a UUID), shown on the [Organization](https://platform.claude.com/settings/organization) page (`platform.claude.com/settings/organization`) in the Claude Console. | A **CA certificate** that you generate and [register on the tunnel](https://platform.claude.com/docs/en/agents-and-tools/mcp-tunnels/console#add-a-ca-certificate). |

    With programmatic access, your stack fetches the tunnel token through the Tunnels API, generates the CA and server certificate locally (the private key never leaves your environment), and registers only the CA’s public certificate with Anthropic. You’re still responsible for securing the private keys and renewing the server certificate before it expires.
  </Step>
</Steps>

Your organization can have up to 10 active tunnels. Creating a tunnel does not establish any connectivity; that occurs once your stack dials in with the tunnel token and a CA certificate is registered.

## Get the connection details

Open the tunnel. The detail page shows a **Connection** section with the domain and token and a **Certificates** section.

| Field | Description |
| ----- | ----- |
| **Domain** | Copy the assigned `abcd1234.tunnel.anthropic.com` value. Your proxy’s routes are subdomains of this domain. |
| **Token** | Click the eye icon (**Show token**) to fetch the tunnel token, then use the copy icon to copy it into your tunnel stack’s secret store. Click **Rotate token** to invalidate the current token and issue a new one. |

<Note>
  Every reveal and rotation is recorded in your organization’s [Compliance API](https://platform.claude.com/docs/en/manage-claude/compliance-api) activity log. Rotation does not sever cloudflared connections that are already established, so you can rotate, redeploy with the new value, and let the old connections drain.
</Note>

## Add a CA certificate

Anthropic verifies [inner TLS](https://platform.claude.com/docs/en/agents-and-tools/mcp-tunnels/concepts#components) to your [proxy](https://platform.claude.com/docs/en/agents-and-tools/mcp-tunnels/concepts#components) against the CA certificates you register on the tunnel. A tunnel with no active certificates cannot accept connections, and does not appear in the agent MCP server picker until one is registered.

<Steps>
  <Step title="Find the Certificates section">
    On the tunnel’s detail page, scroll to the **Certificates** section and click **Add certificate**.
  </Step>

  <Step title="Provide the certificate">
    Click **Choose file** to select a `.pem`, `.crt`, or `.cer` file, drag the file onto the text area, or paste the PEM block directly. The modal window rejects private-key material and content that isn’t a `-----BEGIN CERTIFICATE-----` block. The file must be 8 kB or smaller.
  </Step>

  <Step title="Add the certificate">
    Click **Add certificate**. The fingerprint and expiry appear in the certificate list, and the slot count on the section header increments.
  </Step>
</Steps>

A tunnel holds up to two active certificates so you can rotate without downtime: register the new certificate alongside the old one, redeploy your proxy with the new key pair, confirm traffic is flowing, then click **Revoke** on the old certificate’s row. Revoked certificates remain visible in the list with a **Revoked** badge.

## Deploy the tunnel stack

The tunnel exists in the Console, but no traffic flows until the tunnel stack is running inside your network and dialed in with the tunnel token. Follow one of the deploy guides:

<CardGroup cols={2}>
  <Card title="Deploy with Docker Compose" icon="cube" href="https://platform.claude.com/docs/en/agents-and-tools/mcp-tunnels/deploy-compose">
    Run the tunnel stack on a single host. Both programmatic-access and manual flows.
  </Card>

  <Card title="Deploy with Helm" icon="stack" href="https://platform.claude.com/docs/en/agents-and-tools/mcp-tunnels/deploy-helm">
    Run the tunnel stack on a Kubernetes cluster. Both programmatic-access and manual flows.
  </Card>
</CardGroup>

## Use the tunnel in an agent

Once your stack is running, add a tunneled MCP server to an agent when you create a [Claude Managed Agents](https://platform.claude.com/docs/en/managed-agents/overview) session. To call the same servers from the Messages API instead, see [Use the tunneled MCP servers](https://platform.claude.com/docs/en/agents-and-tools/mcp-tunnels/claude-platform/overview#use-the-tunneled-mcp-servers).

<Steps>
  <Step title="Open the Create session dialog box">
    In the Claude Console, go to the [Sessions](https://platform.claude.com/sessions) page (`platform.claude.com/sessions`). In the workspace picker in the sidebar, select the workspace that holds the tunnel. Click **Create session**.
  </Step>

  <Step title="Create a new agent">
    From the **Agent** dropdown menu, select **Create new agent**, because the dialog box can add MCP servers only to a new agent. Enter a name for the agent in the **Name** field.
  </Step>

  <Step title="Add the MCP server">
    Under **MCP servers**, click **MCP server**. On the card that appears, open the **Select a server** dropdown menu and select your tunnel from the top of the list. Only tunnels in the selected workspace that have an [active CA certificate](https://platform.claude.com/docs/en/agents-and-tools/mcp-tunnels/console#add-a-ca-certificate) are listed.
  </Step>

  <Step title="Enter the subdomain and path">
    In the **Subdomain** field, enter the subdomain that your proxy’s `routes` map sends to the MCP server, such as `wiki`. In the **Path** field, enter the path that the MCP server expects, such as `mcp`. Check that the **Resolves to** line shows your subdomain and path under the tunnel domain, such as `https://wiki.abcd1234.tunnel.anthropic.com/mcp`.
  </Step>

  <Step title="Add a credential if the MCP server needs one">
    The tunnel carries traffic to the upstream MCP server but does not authenticate to it. If the server requires OAuth or a bearer token, click **Connect** on the card and save a credential in a vault. If the card shows **Needs vault** instead, go to **Credential vaults** and add a vault that holds a credential for the **Resolves to** URL. If the server requires no authentication, ignore **Connect** or **Needs vault** on the card. To learn how vaults work, see [Authenticate with vaults](https://platform.claude.com/docs/en/managed-agents/vaults).
  </Step>

  <Step title="Select an environment">
    In the **Environment** field, above **MCP servers**, select an environment. If no warning appears below the field, go to the next step. If a warning says that the environment blocks MCP servers, click **Edit environment**, which opens the environment in a new browser tab. Under **Networking**, add the host from the **Resolves to** line, such as `wiki.abcd1234.tunnel.anthropic.com`, to **Allowed hosts**. Leave the **Allow MCP servers** checkbox unchecked, as the [Limit the network](https://platform.claude.com/docs/en/managed-agents/secure-deployment#limit-the-network) section recommends. Click **Save** and return to the browser tab with the dialog box.
  </Step>

  <Step title="Create the session">
    Under **Credential vaults**, remove any vault that the session does not need. If a vault remains, select the checkbox that confirms you are authorized to use it. In the dialog box, click **Create session**. The Console saves the agent and opens the session.
  </Step>

  <Step title="Test the connection">
    Ask the agent to use one of the MCP server’s tools. You should see a tool call followed by its result. If the agent can’t reach the server, see [Troubleshoot MCP tunnels](https://platform.claude.com/docs/en/agents-and-tools/mcp-tunnels/troubleshooting).
  </Step>
</Steps>

## Archive a tunnel

Archiving immediately stops the tunnel from accepting connections and is permanent.

In the Claude Console, go to the [MCP tunnels](https://platform.claude.com/workspaces/default/resources/mcp-tunnels) page (`platform.claude.com/workspaces/default/resources/mcp-tunnels`). In the workspace picker in the sidebar, select the workspace that holds the tunnel. Open the row menu for the tunnel and select **Archive**. Archived tunnels remain visible when you filter the list by **Archived** or **All**.

## Next steps

<CardGroup cols={2}>
  <Card title="Deploy with Helm" icon="stack" href="https://platform.claude.com/docs/en/agents-and-tools/mcp-tunnels/deploy-helm">
    Install on a Kubernetes cluster using the Anthropic Helm chart.
  </Card>

  <Card title="Security" icon="lock" href="https://platform.claude.com/docs/en/agents-and-tools/mcp-tunnels/security">
    Hardening guidance, credential rotation, and breach response.
  </Card>
</CardGroup>