---
title: MCP tunnel architecture on Claude Platform
url: https://platform.claude.com/docs/en/agents-and-tools/mcp-tunnels/concepts
description: Canonical names for the parts of an MCP tunnel deployment, the two credential-provisioning modes, and the connection model.
---

<Note>
  MCP tunnels on Claude Platform are in research preview. [Request access](https://claude.com/form/mcp-tunnels) to try them. For Claude Enterprise, see [MCP tunnels in Claude Enterprise](https://platform.claude.com/docs/en/agents-and-tools/mcp-tunnels/claude-enterprise/overview).
</Note>

This page defines the terms used throughout the [MCP tunnels](https://platform.claude.com/docs/en/agents-and-tools/mcp-tunnels/overview) documentation for Claude Platform. Several components appear under different names in configuration files, container images, and prose; the following tables give one canonical name for each and list the aliases you might encounter.

## Components

| Term | Definition | Also appears as |
| ----- | ----- | ----- |
| **Tunnel stack** | The two containers you run inside your network to attach to a tunnel: the proxy and cloudflared. One stack serves one tunnel and can be replicated across hosts for availability. With programmatic access, the setup component runs alongside the stack to provision credentials. | the stack, the MCP tunnel stack, the tunnel deployment, your deployment |
| **Proxy** | Anthropic’s routing component. Terminates inner TLS, validates that upstream IPs fall within an allowed range, and routes each request to an upstream MCP server based on hostname. | `mcp-proxy` (image name, Compose service name, and Helm container name), `mcp-gateway` (container-internal config path `/etc/mcp-gateway/config.yaml` and Helm `gateway.config.*` values prefix) |
| **cloudflared** | Cloudflare’s open-source tunnel connector. Initiates the outbound-only connections from your network to the tunnel edge and carries encrypted traffic between the edge and the proxy. Not related to a Managed Agent. | the outbound connector, the tunnel connector |
| **Setup component** | The `setup` binary, shipped inside the `mcp-proxy` image. With programmatic access it authenticates over Workload Identity Federation, fetches the tunnel token, generates a CA and server certificate, and registers the CA with Anthropic. Also provides `renew-cert`. | setup Job (the Helm pre-install hook), `setup` service (the Compose profile), setup hook, setup binary, setup CLI |
| **Tunnel edge** | The Cloudflare edge servers that cloudflared dials out to (IP ranges `198.41.192.0/19` and `2606:4700:a0::/44`, port 7844 TCP and UDP). The tunnel that runs over them is provisioned and controlled by Anthropic; Cloudflare operates the underlying network. | the edge, the Anthropic-operated tunnel edge |
| **Inner TLS** | A second TLS handshake carried inside the tunnel’s plaintext WebSocket stream, between Anthropic’s back end and your proxy. The proxy presents a server certificate signed by a CA you registered on the tunnel. Because only you hold the private key, the transport provider cannot read request or response payloads. | the inner TLS handshake |
| **Upstream MCP server** | An MCP server running in your private network that the proxy routes to. Each upstream is exposed as one subdomain under your tunnel domain. | upstream, routed MCP server, tunneled MCP server |

## Credential provisioning

The tunnel stack needs two credentials at runtime: the **tunnel token**, which authenticates cloudflared’s outbound connection, and a **server certificate** signed by a CA registered on the tunnel, which the proxy presents during the inner TLS handshake. There are two ways to supply them, presented throughout this guide as a pair of tabs.

| Mode | How credentials reach the stack | Helm chart name | Tab label |
| ----- | ----- | ----- | ----- |
| **Programmatic access** | The setup component authenticates to the Tunnels API through [Workload Identity Federation](https://platform.claude.com/docs/en/manage-claude/workload-identity-federation), fetches the tunnel token, generates a CA and server certificate locally, and registers the CA. No long-lived secret is copied by hand. Requires a federation rule with the `workspace:manage_tunnels` scope. | Managed mode (`setup.enabled: true`, the default) | **With programmatic access** |
| **Manual** | You copy the tunnel token from the Claude Console, generate a CA and server certificate yourself (for example with `openssl`), register the CA in the Console, and supply the token and certificate to the stack as secrets. No setup component runs. | External mode (`setup.enabled: false`) | **Without programmatic access** |

These modes are also referred to as **the programmatic flow** and **the manual flow** in the deploy guides.

## Connection model

Two directions are at work in a tunnel, and they point opposite ways:

* **Connection direction:** cloudflared dials **outbound** from your network to the tunnel edge. Your firewall sees only egress on port 7844; no inbound port is opened.
* **Request direction:** once that connection is established, MCP requests travel **from Anthropic toward your network** over it, through cloudflared to the proxy, and on to the upstream MCP server.

The phrase “outbound-only” describes the connection, not the requests carried over it.

Inner TLS spans Anthropic’s back end and your proxy. cloudflared and the tunnel edge sit between them on the wire but see only ciphertext; the proxy is the first place inside your network where MCP request payloads are readable.

```mermaid
sequenceDiagram
  accTitle: How a request reaches an MCP server through a tunnel
  accDescr: cloudflared, the proxy, and the upstream MCP server run inside your network. cloudflared opens an outbound connection on port 7844 to the tunnel edge on the Cloudflare network. The connection stays open, and no inbound port is opened. The Anthropic backend sends an MCP request to the tunnel edge over outer mTLS. The edge carries it over the open connection to cloudflared, which passes it to the proxy on localhost:8080. Inner TLS spans the Anthropic backend to the proxy and terminates at the proxy. The proxy routes the request by hostname to the upstream MCP server. The response returns along the same path, reversed.
  participant A as Anthropic<br/>backend
  participant E as Tunnel edge<br/>(Cloudflare network)
  participant C as cloudflared
  participant P as Proxy
  participant M as Upstream<br/>MCP server

  note over C,M: Inside your network

  C->>E: 1. Outbound connection (port 7844)
  note over C,E: Connection stays open.<br/>No inbound port is opened.

  A->>E: 2. MCP request (outer mTLS)
  E->>C: carried over the open connection
  C->>P: localhost:8080
  note over A,P: Inner TLS spans Anthropic backend to proxy.<br/>Terminates at the proxy.
  P->>M: 3. Route by hostname
  M-->>P: response
  P-->>A: response (same path, reversed)
```

## See also

* [MCP tunnels on Claude Platform](https://platform.claude.com/docs/en/agents-and-tools/mcp-tunnels/claude-platform/overview) for the security model and shared-responsibility table
* [MCP tunnels reference](https://platform.claude.com/docs/en/agents-and-tools/mcp-tunnels/reference) for proxy configuration fields, certificate requirements, and the setup component