---
title: MCP tunnels reference for Claude Platform
url: https://platform.claude.com/docs/en/agents-and-tools/mcp-tunnels/reference
description: Proxy configuration fields, the Tunnels REST API, certificate requirements, and the setup component.
---

<Note>
  MCP tunnels on Claude Platform are in research preview. [Request access](https://claude.com/form/mcp-tunnels) to try them. For Claude Enterprise, see [MCP tunnels in Claude Enterprise](https://platform.claude.com/docs/en/agents-and-tools/mcp-tunnels/claude-enterprise/overview).
</Note>

## Proxy configuration

The [MCP tunnel proxy](https://platform.claude.com/docs/en/agents-and-tools/mcp-tunnels/concepts#components) reads its configuration from `/etc/mcp-gateway/config.yaml` (Compose) or the rendered ConfigMap (Helm, populated from `gateway.config.*`).

| Field | Description | Default |
| ----- | ----- | ----- |
| `listen_addr` | Address and port to listen on. | Required |
| `log_level` | Logging verbosity: `debug`, `info`, `warn`, or `error`. | `info` |
| `shutdown_timeout` | How long to wait for in-flight requests during graceful shutdown. | `30s` |
| `tunnel_domain` | Base domain assigned to the tunnel. When set, route lookup strips this suffix from incoming hostnames so `routes` keys can be bare subdomains (`wiki`). When empty, `routes` keys must be exact full hostnames. | Required when `routes` keys are bare subdomains |
| `tls.cert_file` | Path to the server TLS certificate. | Required |
| `tls.key_file` | Path to the server TLS private key. | Required |
| `routes` | Map of subdomain or full hostname to upstream URL. See [Route matching](https://platform.claude.com/docs/en/agents-and-tools/mcp-tunnels/reference#route-matching). | Required |
| `upstream.allowed_ips` | IPv4 CIDR ranges or single addresses the proxy is allowed to connect to. Mutually exclusive with `disable_ip_validation`. | RFC1918 private ranges |
| `upstream.disable_ip_validation` | Disable upstream IP validation entirely. Mutually exclusive with `allowed_ips`. | `false` |
| `upstream.tls.ca_file` | CA bundle for validating upstream TLS. | None |
| `upstream.tls.include_system_cas` | Also trust the system CA bundle for upstream TLS. | `false` |

For `https://` upstream routes, set at least one of `upstream.tls.ca_file` or `upstream.tls.include_system_cas`; otherwise the proxy has no trust anchor for the upstream certificate.

### Route matching

`routes` is a flat string map (`map[string]string`), not a list. The proxy looks up the incoming hostname by exact match first, then by stripping the `tunnel_domain` suffix and matching the remaining subdomain. The match considers only the hostname; the request path and query string are forwarded to the [upstream MCP server](https://platform.claude.com/docs/en/agents-and-tools/mcp-tunnels/concepts#components) unchanged.

Each upstream value must be exactly `scheme://host:port`. The port is mandatory. Including a path is rejected at config load with `invalid upstream (must be scheme://host:port)`.

## Tunnels API

The Tunnels REST API lives at `/v1/tunnels` and supports creating, listing, and archiving tunnels, registering CA certificates, and revealing or rotating the tunnel token. See the [Tunnels API reference](https://platform.claude.com/docs/en/api/beta/tunnels/list) for all endpoints, request and response schemas, and examples.

<Note>
  The previous Admin API surface at `/v1/organizations/tunnels` (beta header `mcp-tunnels-2026-05-19`, scope `org:manage_tunnels`) continues to work during a migration window and remains documented in the [Admin API reference](https://platform.claude.com/docs/en/api/beta/organization/mcp_tunnels) with a deprecation notice. To migrate, update the path to `/v1/tunnels`, the beta header to `mcp-tunnels-2026-06-22`, and your WIF token scope to `workspace:manage_tunnels`.
</Note>

All MCP tunnels endpoints require an access token with the `workspace:manage_tunnels` scope obtained through [Workload Identity Federation](https://platform.claude.com/docs/en/manage-claude/workload-identity-federation). Admin API keys are not accepted.

The token and headers in this section are for Claude Platform. A tunnel in Claude Enterprise has its own [tunnel credentials](https://platform.claude.com/docs/en/agents-and-tools/mcp-tunnels/claude-enterprise/limits#tunnel-credentials).

Required headers on every request:

| Header | Value |
| ----- | ----- |
| `Authorization` | `Bearer <token>` (the WIF-exchanged token) |
| `anthropic-version` | `2026-10-21` |
| `anthropic-beta` | `mcp-tunnels-2026-06-22` |

## Certificate requirements

The [setup component](https://platform.claude.com/docs/en/agents-and-tools/mcp-tunnels/concepts#components) generates compliant certificates automatically. These requirements apply only if you issue certificates through your own PKI.

### CA certificate

Upload with `POST /v1/tunnels/{tunnel_id}/certificates`. A tunnel can hold up to two active CA certificates at a time, which allows zero-downtime rotation.

* PEM-encoded, single certificate, up to 8 kB.
* `BasicConstraints` extension present with `CA:TRUE`, marked critical.
* `SubjectKeyIdentifier` extension present.
* `KeyUsage` includes `keyCertSign`.
* Within its validity period.
* RSA 2048-bit or larger, or ECDSA P-256 or larger, with a SHA-256 or stronger signature.

### Server certificate

Presented by the proxy during [inner TLS](https://platform.claude.com/docs/en/agents-and-tools/mcp-tunnels/concepts#components).

* Signed directly by a registered CA (no intermediates).
* `AuthorityKeyIdentifier` extension present and matching the CA’s `SubjectKeyIdentifier`.
* Subject Alternative Name includes a DNS name matching `<route>.<tunnel-domain>`. A wildcard `*.<tunnel-domain>` covers all routes.
* If the `ExtendedKeyUsage` extension is present, it includes `serverAuth`.
* Within its validity period.
* RSA 2048-bit or larger, or ECDSA P-256 or larger, with a SHA-256 or stronger signature.

The setup component generates an ECDSA P-256 CA with 5-year validity and an RSA 4096-bit server certificate with a wildcard SAN and 90-day validity.

## Setup component

The setup component ships inside the `mcp-proxy` image as the `setup` binary. Run it with `docker compose run --rm setup <subcommand>` (Compose) or rely on the chart’s hooks and CronJobs (Helm).

### `setup init`

Attaches to an existing tunnel (or creates one when no tunnel ID is supplied), then generates a CA and server certificate, registers the CA, retrieves the tunnel token, and writes all outputs to the destination.

| Flag | Description | Default |
| ----- | ----- | ----- |
| `--api-url` | Claude API base URL. Also read from `API_URL`. | Required |
| `--tunnel-id` | Tunnel ID to attach to (`tnl_...`). Also read from `TUNNEL_ID`. When omitted, a new tunnel is created; a tunnel ID already stored in the output is reused on re-runs. | None (create a tunnel) |
| `--output` | Output destination: `dir:/path` or `k8s-secret:NAME`. The Helm chart passes `k8s-secret:<release>`. | `k8s-secret:mcp-tunnel` (auto-detected when running in a Kubernetes pod; required otherwise) |
| `--cert-duration` | Server certificate validity period. | `2160h` (90 days) |
| `--token-version` | Change-detection string. A new value triggers token rotation on re-run. The Helm chart and the Compose example both pass `1` as the initial value. | None |

The command authenticates through [Workload Identity Federation](https://platform.claude.com/docs/en/manage-claude/workload-identity-federation). It reads `ANTHROPIC_FEDERATION_RULE_ID`, `ANTHROPIC_ORGANIZATION_ID`, `ANTHROPIC_WORKSPACE_ID` (optional), and exactly one of `ANTHROPIC_IDENTITY_TOKEN_FILE` or `ANTHROPIC_IDENTITY_TOKEN`. See the [WIF reference](https://platform.claude.com/docs/en/manage-claude/wif-reference) for the current semantics of these variables; the setup component derives the service account from the federation rule, so it does not require `ANTHROPIC_SERVICE_ACCOUNT_ID` separately.

### `setup renew-cert`

Issues a new server certificate signed by the stored CA. Makes no API calls.

| Flag | Description | Default |
| ----- | ----- | ----- |
| `--output` | Output destination: `dir:/path` or `k8s-secret:NAME`. The Helm chart passes `k8s-secret:<release>`. | `k8s-secret:mcp-tunnel` (auto-detected when running in a Kubernetes pod; required otherwise) |
| `--cert-duration` | New certificate validity period. | `2160h` (90 days) |
| `--renew-before` | Skip renewal if the existing certificate has more than this duration remaining. | `0` (always renew) |

Setting `--renew-before=720h` makes the command a no-op when more than 30 days of validity remain, so it’s safe to run on a fixed schedule.