---
title: MCP tunnels security on Claude Platform
url: https://platform.claude.com/docs/en/agents-and-tools/mcp-tunnels/security
description: Hardening guidance, credential rotation, breach response, and teardown for MCP tunnel deployments.
---

<Note>
  MCP tunnels on Claude Platform are in research preview. [Request access](https://claude.com/form/mcp-tunnels) to try them. For Claude Enterprise, see [MCP tunnels in Claude Enterprise](https://platform.claude.com/docs/en/agents-and-tools/mcp-tunnels/claude-enterprise/overview).
</Note>

The tunnel architecture provides strong defaults (outbound-only connectivity, end-to-end encryption, and IP validation), but the overall security of your [tunnel stack](https://platform.claude.com/docs/en/agents-and-tools/mcp-tunnels/concepts#components) also depends on how you configure and operate it. This page covers recommended hardening, breach response, and how to decommission a tunnel.

Claude Enterprise has its own steps for these tasks. See [Track expiry dates](https://platform.claude.com/docs/en/agents-and-tools/mcp-tunnels/claude-enterprise/maintain#track-expiry-dates), [Respond to a compromised MCP tunnel in Claude Enterprise](https://platform.claude.com/docs/en/agents-and-tools/mcp-tunnels/claude-enterprise/respond-to-a-compromise), or [Remove an MCP tunnel in Claude Enterprise](https://platform.claude.com/docs/en/agents-and-tools/mcp-tunnels/claude-enterprise/remove-a-tunnel).

## Best practices

* **Require OAuth on every MCP server.** Configure each [upstream MCP server](https://platform.claude.com/docs/en/agents-and-tools/mcp-tunnels/concepts#components) to require OAuth as described in the [MCP authorization spec](https://modelcontextprotocol.io/specification/2025-11-25/basic/authorization). OAuth provides defense in depth on top of the tunnel’s transport authentication and allows user-level authorization at the data layer.
* **Enable SSO for your organization.** Tunnels, federation rules, and service accounts are managed in the Claude Console. SSO enforces your identity provider’s session controls on the admins who can change them.
* **Restrict `upstream.allowed_ips`.** Use the smallest CIDR ranges that cover your MCP servers. This is the [proxy](https://platform.claude.com/docs/en/agents-and-tools/mcp-tunnels/concepts#components)’s primary SSRF defense.
* **Monitor logs.** Alert on warnings, errors, and unusual traffic patterns from the tunnel stack.
* **Rotate credentials.** Rotate the server certificate and tunnel token on a regular schedule, and immediately if you suspect compromise.
* **Keep images updated.** Track new proxy releases and pin images by SHA-256 digest.
* **Limit network reach.** The proxy and [cloudflared](https://platform.claude.com/docs/en/agents-and-tools/mcp-tunnels/concepts#components) should only be able to reach the destinations listed in the [network requirements](https://platform.claude.com/docs/en/agents-and-tools/mcp-tunnels/claude-platform/overview#network-requirements). Use NetworkPolicy (Kubernetes) or host firewall rules (Compose).
* **Limit MCP server scope.** Each server should expose only the tools and data required for its purpose.
* **Protect credentials at rest.** Apply your organization’s secrets-management practices to private keys and tunnel tokens.

## Respond to a suspected breach

If you believe your tunnel token, TLS keys, or proxy host has been compromised:

<Steps>
  <Step title="Stop the tunnel stack">
    <Tabs>
      <Tab title="Helm">
        ```bash
        helm uninstall mcp-tunnel -n mcp-tunnel
        ```
      </Tab>

      <Tab title="Docker Compose">
        ```bash
        docker compose down --timeout 0
        ```
      </Tab>
    </Tabs>
  </Step>

  <Step title="Detach the upstream MCP servers">
    Remove the upstream MCP servers from any Managed Agent sessions that use them, and stop passing their URLs in the `mcp_servers` block of Messages API requests.
  </Step>

  <Step title="Archive the tunnel">
    Archiving invalidates the tunnel token and detaches the domain. In the Console, [archive the tunnel](https://platform.claude.com/docs/en/agents-and-tools/mcp-tunnels/console#archive-a-tunnel) from the **MCP tunnels** list. To archive over the API instead, see [Archive a tunnel](https://platform.claude.com/docs/en/api/beta/tunnels/archive).
  </Step>

  <Step title="Contact Anthropic">
    Report the suspected compromise to Anthropic support.
  </Step>

  <Step title="Rotate downstream credentials">
    Re-provision a fresh tunnel and rotate any OAuth tokens that the affected MCP servers issued.
  </Step>

  <Step title="Review logs before restoring service">
    Inspect proxy, cloudflared, and MCP server logs for the window of suspected compromise before bringing the new tunnel online.
  </Step>
</Steps>

## Tear down a tunnel

Follow these steps to decommission a tunnel and remove all stored credentials.

<Steps>
  <Step title="Stop the tunnel stack">
    <Tabs>
      <Tab title="Helm">
        ```bash
        helm uninstall mcp-tunnel -n mcp-tunnel
        ```
      </Tab>

      <Tab title="Docker Compose">
        ```bash
        docker compose down
        ```
      </Tab>
    </Tabs>
  </Step>

  <Step title="Archive the tunnel">
    In the Console, [archive the tunnel](https://platform.claude.com/docs/en/agents-and-tools/mcp-tunnels/console#archive-a-tunnel) from the **MCP tunnels** list.
  </Step>

  <Step title="Remove stored credentials">
    <Tabs>
      <Tab title="Helm">
        With programmatic access, the setup component created a single Secret named after the release. Without programmatic access, you created `mcp-tunnel-token` and `mcp-tunnel-cert` yourself. Delete whichever apply:

        ```bash
        kubectl -n mcp-tunnel delete secret \
          mcp-tunnel mcp-tunnel-token mcp-tunnel-cert \
          --ignore-not-found
        ```
      </Tab>

      <Tab title="Docker Compose">
        Private keys and certificates live in `data/`. The tunnel token lives in `data/tunnel-token` (programmatic flow) or in your shell environment (manual flow). The `config/` directory and `docker-compose.yaml` contain no secrets; keep them if you plan to re-provision, or remove them as well.

        ```bash
        sudo rm -rf data
        ```
      </Tab>
    </Tabs>
  </Step>
</Steps>