---
title: Troubleshoot MCP tunnels on Claude Platform
url: https://platform.claude.com/docs/en/agents-and-tools/mcp-tunnels/troubleshooting
description: Diagnose connectivity, TLS, IP validation, and OAuth routing issues in a tunnel stack.
---

<Note>
  MCP tunnels on Claude Platform are in research preview. [Request access](https://claude.com/form/mcp-tunnels) to try them. For Claude Enterprise, see [MCP tunnels in Claude Enterprise](https://platform.claude.com/docs/en/agents-and-tools/mcp-tunnels/claude-enterprise/overview).
</Note>

A request through the tunnel can fail at one of three layers; diagnose them in order: the outbound connection to the [tunnel edge](https://platform.claude.com/docs/en/agents-and-tools/mcp-tunnels/concepts#components), the [inner TLS](https://platform.claude.com/docs/en/agents-and-tools/mcp-tunnels/concepts#components) from Anthropic to your [proxy](https://platform.claude.com/docs/en/agents-and-tools/mcp-tunnels/concepts#components), then routing and IP validation toward the [upstream MCP server](https://platform.claude.com/docs/en/agents-and-tools/mcp-tunnels/concepts#components).

## Quick reference

| Symptom | Cause | Fix |
| ----- | ----- | ----- |
| Tunnel doesn’t appear in the agent MCP server picker | The picker only lists tunnels in the session’s workspace that have at least one active certificate. | Register a CA certificate, or open the session in the workspace the tunnel was created in. |
| Caller sees HTTP 500; [cloudflared](https://platform.claude.com/docs/en/agents-and-tools/mcp-tunnels/concepts#components) logs `No ingress rules were defined` | cloudflared has no local target. | Add `--url http://localhost:8080` and `network_mode: "service:mcp-proxy"` to the cloudflared service. |
| Proxy logs `no route for host` | `tunnel_domain` doesn’t match the assigned domain, or `config.yaml` was edited without restarting. | Set `tunnel_domain` to the exact domain shown on the tunnel detail page, then restart the proxy (`docker compose restart mcp-proxy`). |
| Proxy logs `IP validation failed: <ip> is not a private address` | Upstream MCP server resolves outside RFC1918. | See [Upstream IP validation](https://platform.claude.com/docs/en/agents-and-tools/mcp-tunnels/troubleshooting#upstream-ip-validation). |
| Proxy exits with `cannot unmarshal !!seq into map[string]string` | `routes` is a YAML list. | Use `routes: { name: http://host:port }`. |
| Proxy exits with `open /data/tls.key: permission denied` | The key is `0600`; the proxy container runs non-root. | `chmod 644 data/tls.key`. |
| `curl https://<proxy>:8080` fails with `wrong version number` | Expected; the listener is plaintext WebSocket. TLS occurs inside the WS stream. | Verify through a [Managed Agent or the Messages API](https://platform.claude.com/docs/en/agents-and-tools/mcp-tunnels/claude-platform/overview#use-the-tunneled-mcp-servers) instead. |

The following sections cover failures that need more than a one-line fix.

## OAuth fails behind a source-IP allowlist

OAuth flows fail when your authorization server’s source-IP allowlist blocks Anthropic’s back end from reaching `/token`, `/register`, and the discovery endpoints. If you’d rather not allowlist Anthropic’s egress ranges, you can route the backend-to-backend OAuth calls through the tunnel while keeping the browser-facing `/authorize` endpoint on your existing public hostname.

<Steps>
  <Step title="Add a proxy route for the authorization server">
    ```yaml
    routes:
      mcp: http://your-mcp-server:8080
      auth: http://your-auth-server:8080
    ```

    Restart the proxy after editing `routes` (`docker compose restart mcp-proxy`, or `helm upgrade`).
  </Step>

  <Step title="Serve split-endpoint discovery metadata">
    Your authorization server’s `/.well-known/oauth-authorization-server` response should point `authorization_endpoint` at your existing allowlisted hostname and everything else at the tunnel:

    ```json
    {
      "issuer": "https://auth.<tunnel-domain>",
      "authorization_endpoint": "https://<your-allowlisted-host>/authorize",
      "token_endpoint": "https://auth.<tunnel-domain>/token",
      "registration_endpoint": "https://auth.<tunnel-domain>/register",
      "code_challenge_methods_supported": ["S256"]
    }
    ```
  </Step>

  <Step title="Point the MCP server at the tunnel issuer">
    Your MCP server’s `/.well-known/oauth-protected-resource` response should reference the tunnel hostname as its authorization server:

    ```json
    {
      "resource": "https://mcp.<tunnel-domain>",
      "authorization_servers": ["https://auth.<tunnel-domain>"]
    }
    ```
  </Step>
</Steps>

With this configuration, the user’s browser requests `/authorize` on your existing hostname (which your allowlist already includes), whereas Anthropic’s back end reaches `/token`, `/register`, and the discovery documents through the tunnel.

## Setup component authentication failures

The [setup component](https://platform.claude.com/docs/en/agents-and-tools/mcp-tunnels/concepts#components) (Helm Job or Compose `setup` service) authenticates to the Tunnels API by exchanging an OIDC JWT through your federation rule. When the exchange fails, see [Troubleshoot a failed exchange](https://platform.claude.com/docs/en/manage-claude/wif-reference#troubleshoot-a-failed-exchange) in the Workload Identity Federation reference; the failure modes (subject, audience, issuer, JWKS, lifetime) are the same.

Tunnels-specific causes:

* The chart’s default audience is `api.anthropic.com` (no scheme). If your rule’s audience is `https://api.anthropic.com`, set `api.wif.audience` to match.
* A `403` from the Tunnels API after a successful exchange means the rule’s scope doesn’t include `workspace:manage_tunnels`, or the rule’s service account isn’t a member of the tunnel’s workspace. Set the scope and add the service account to the workspace.

On Helm, the setup component runs as a pre-install hook Job. On failure, the Job is left behind for inspection (`kubectl logs job/mcp-tunnel-setup -n mcp-tunnel`). Helm doesn’t manage hook resources, so delete it before retrying:

```bash
helm uninstall mcp-tunnel -n mcp-tunnel
kubectl -n mcp-tunnel delete job mcp-tunnel-setup
```

## Tunnel won’t connect

Check the cloudflared logs first. Common causes:

* The `TUNNEL_TOKEN` is missing, expired, or copied incorrectly.
* A firewall is blocking outbound TCP/UDP on port 7844 to the tunnel edge.

cloudflared might also log warnings about UDP receive buffer sizes; this is a QUIC tuning hint, not an error.

## Certificate errors

When Anthropic rejects the proxy’s certificate during inner TLS, the proxy logs `tls handshake failed`. Verify that:

* The server certificate has not expired.
* The certificate’s Subject Alternative Name matches `*.<tunnel-domain>`.
* The signing CA is registered with Anthropic for this tunnel.

See the [certificate requirements](https://platform.claude.com/docs/en/agents-and-tools/mcp-tunnels/reference#certificate-requirements) for the full validation rules.

## Upstream IP validation

For SSRF protection, the proxy only dials addresses in the RFC1918 private ranges (`10.0.0.0/8`, `172.16.0.0/12`, `192.168.0.0/16`) by default. Only IPv4 is supported for the proxy-to-upstream connection. (The cloudflared-to-edge egress range in [Network requirements](https://platform.claude.com/docs/en/agents-and-tools/mcp-tunnels/claude-platform/overview#network-requirements) is a different hop.)

If the proxy logs `IP validation failed: <ip> is not a private address`, the upstream hostname resolved outside that set. On Kubernetes, some managed distributions allocate the Service CIDR outside RFC1918; if `kubectl get svc kubernetes -n default -o jsonpath='{.spec.clusterIP}'` returns an address outside the private ranges, look up your cluster’s Service CIDR and add it.

If the address is legitimate, add the narrowest covering CIDR to `upstream.allowed_ips`. Setting `allowed_ips` **replaces** the RFC1918 default rather than extending it, so include the private ranges your other upstream MCP servers use:

```yaml config/mcp-proxy.yaml
upstream:
  allowed_ips:
    - 10.0.0.0/8
    - 172.16.0.0/12
    - 192.168.0.0/16
    - 127.0.0.0/8       # loopback, for local testing only
```

<Warning>
  Avoid `0.0.0.0/0` outside of local testing; it disables SSRF protection entirely.
</Warning>
