---
title: Set up a forward proxy for an MCP tunnel in Claude Enterprise
url: https://platform.claude.com/docs/en/agents-and-tools/mcp-tunnels/claude-enterprise/forward-proxy
description: Send the tunnel stack's outbound connections through your network's HTTP forward proxy, including one that intercepts TLS.
---

The setup component and the tunnel client of the [tunnel stack](https://platform.claude.com/docs/en/agents-and-tools/mcp-tunnels/claude-enterprise/overview#how-it-works) can connect to Anthropic through your network’s HTTP forward proxy. That proxy is separate from the stack’s own proxy, `mcp-proxy`.

## Prerequisites

For a new install, follow this page before you start the [Helm setup](https://platform.claude.com/docs/en/agents-and-tools/mcp-tunnels/claude-enterprise/setup) or [Docker Compose setup](https://platform.claude.com/docs/en/agents-and-tools/mcp-tunnels/claude-enterprise/setup-docker-compose). For any install, you need the following:

* If you already wrote them, as for a running stack or a failed setup, the [`values.yaml` file](https://platform.claude.com/docs/en/agents-and-tools/mcp-tunnels/claude-enterprise/setup#write-values-yaml) on Helm or the [`docker-compose.yaml` and `.env` files](https://platform.claude.com/docs/en/agents-and-tools/mcp-tunnels/claude-enterprise/setup-docker-compose#write-the-deployment-files) on Docker Compose
* The address of a forward proxy that allows the stack’s [connections to Anthropic](https://platform.claude.com/docs/en/agents-and-tools/mcp-tunnels/claude-enterprise/network-requirements#outbound-connections)
* A path for other outbound connections, such as image pulls
* An entry for the forward proxy’s egress address on your organization’s [IP allowlist](https://platform.claude.com/docs/en/agents-and-tools/mcp-tunnels/claude-enterprise/network-requirements#ip-allowlist), if it has one
* Docker, [cosign 3 or later](https://docs.sigstore.dev/cosign/system_config/installation/), a container registry, your choice of [certificate option](https://platform.claude.com/docs/en/agents-and-tools/mcp-tunnels/claude-enterprise/certificates#choose-who-creates-the-certificates), and your network team’s copy of the forward proxy’s root certificate authority (CA) certificate, if you [build images for TLS interception](https://platform.claude.com/docs/en/agents-and-tools/mcp-tunnels/claude-enterprise/forward-proxy#add-the-ca-to-the-images)

## Choose what the forward proxy inspects

If the forward proxy doesn’t intercept TLS, you only [set the forward proxy’s address](https://platform.claude.com/docs/en/agents-and-tools/mcp-tunnels/claude-enterprise/forward-proxy#set-the-address), [configure the forward proxy](https://platform.claude.com/docs/en/agents-and-tools/mcp-tunnels/claude-enterprise/forward-proxy#configure-the-forward-proxy), and [continue the deployment](https://platform.claude.com/docs/en/agents-and-tools/mcp-tunnels/claude-enterprise/forward-proxy#continue-the-deployment).

If it intercepts TLS, it can read any setup token. A setup token’s holder can add or revoke a CA on the tunnel.

<Warning>
  If the forward proxy inspects all connections, it can also read the connect token and your tunnel hostnames. A holder of both tokens can impersonate the stack’s proxy, so revoke the setup token after setup.
</Warning>

Choose which [tunnel tokens](https://platform.claude.com/docs/en/agents-and-tools/mcp-tunnels/claude-enterprise/limits#tunnel-credentials) it can read:

| Choice | Use when | Trade-off |
| ----- | ----- | ----- |
| Exempt the tunnel client | You want to hide the connect token. The forward proxy sees only the setup component’s requests and its setup token. | Two hostnames need an exemption. [Tenant Restrictions](https://support.claude.com/en/articles/13198485-enforce-network-level-access-control-with-tenant-restrictions) don’t apply to the exempt connections, which carry no Tenant Restrictions header. |
| Inspect all connections | You trust the forward proxy with both tokens. Don’t use it otherwise. | The forward proxy needs WebSocket settings. Once the tunnel client’s image trusts its CA, it can also send its own requests to your MCP servers, so [require OAuth on each server](https://platform.claude.com/docs/en/agents-and-tools/mcp-tunnels/claude-enterprise/security#require-authentication). |

Inspection doesn’t let the forward proxy read MCP requests or responses. They travel inside the inspected connection in a second TLS session, between Anthropic and `mcp-proxy`.

## Set the forward proxy’s address

If you haven’t written this install’s own files yet, skip this section.

Give the setup component and the tunnel client the forward proxy’s address in the `HTTPS_PROXY` environment variable:

* Start the address with `http://`.
* Don’t set `HTTP_PROXY`. You need no `NO_PROXY`, because only connections to Anthropic use the forward proxy.
* If the forward proxy requires credentials, prefer a rule that lets the stack through without them.

<Tabs>
  <Tab title="Helm">
    With Argo CD, turn off automated sync on a running stack until you verify the result.

    Merge the following values into `values.yaml`, and reuse existing keys, such as `tunnel`. Keep credentials out of the address, because the pod spec and the Helm history store it.

    Leave out `networkPolicy` unless you use the [chart’s egress policy](https://platform.claude.com/docs/en/agents-and-tools/mcp-tunnels/claude-enterprise/configuration#egress-policy). If you do, list your own MCP servers, including those in the release’s namespace, because the first `mcpServers` entry ends the default rule that allows pods there.

    With that policy, also allow the forward proxy:

    * **A new install, as in the sample:** Give `anthropic` the forward proxy’s IP ranges and port.
    * **A running stack:** Leave `anthropic` unchanged until a [second egress policy change](https://platform.claude.com/docs/en/agents-and-tools/mcp-tunnels/claude-enterprise/forward-proxy#finish-the-egress-policy), because a new value can cut the old pods’ connections. Add the forward proxy under `mcpServers` with its `cidr` and `port`.

    ```yaml values.yaml
    setup:
      extraEnv:
        - {name: HTTPS_PROXY, value: "http://proxy.example.corp:3128"}
    tunnel:
      client:
        extraEnv:
          - {name: HTTPS_PROXY, value: "http://proxy.example.corp:3128"}
    networkPolicy:
      egress:
        enabled: true
        anthropic: {port: 3128, cidrs: [10.20.0.15/32]}
        mcpServers:
          - {labels: {app: docs-mcp}, namespace: docs, port: 8080}
          - {cidr: 10.0.12.7/32, port: 9000}
    ```
  </Tab>

  <Tab title="Docker Compose">
    In `docker-compose.yaml`, add a line such as `HTTPS_PROXY: http://proxy.example.corp:3128` under `environment` for each of these services:

    * **`tunnel-client`:** Use its existing `environment` key.
    * **`setup`:** Add an `environment` key. If you deleted this service to use your own server certificate, skip it.
  </Tab>
</Tabs>

## Add the forward proxy’s CA to the images

An image whose connections are inspected must trust the forward proxy’s CA. That trust lets the forward proxy read tokens, so build only the images that your [inspection choice](https://platform.claude.com/docs/en/agents-and-tools/mcp-tunnels/claude-enterprise/forward-proxy#choose-what-it-inspects) needs. The two images are `tunnel-client` and `tunnel-gateway`, which runs the setup component and `mcp-proxy`.

If the setup component created a running install’s CA, use the setup token column even after you revoke the token. A later setup run can fail without the forward proxy’s CA.

| Your choice | With a setup token | With [your own certificates](https://platform.claude.com/docs/en/agents-and-tools/mcp-tunnels/claude-enterprise/certificates) and no setup token |
| ----- | ----- | ----- |
| Exempt the tunnel client | `tunnel-gateway` | None, so skip to [Configure the forward proxy](https://platform.claude.com/docs/en/agents-and-tools/mcp-tunnels/claude-enterprise/forward-proxy#configure-the-forward-proxy) |
| Inspect all connections | Both images | `tunnel-client` |

You’re responsible for [keeping the images that you build current](https://platform.claude.com/docs/en/agents-and-tools/mcp-tunnels/claude-enterprise/configuration#keep-your-images-current). To add the CA to the images, follow these steps:

<Steps>
  <Step title="Verify the published images">
    Verify the release, and keep the digests. Your images have no signature from Anthropic, so this check covers only the published ones.

    Anthropic’s release workflow signs the Helm chart and both images, `tunnel-gateway` (the proxy) and `tunnel-client`. Helm, Argo CD, and Docker don’t check these signatures, so check them before each install or upgrade.

    Take the chart version and the three digests from [MCP tunnel releases](https://platform.claude.com/docs/en/agents-and-tools/mcp-tunnels/claude-enterprise/releases), not from the registry, because older signed releases also pass the signature check. Use the version and digests in place of the placeholders in each command, here and in later steps. Each digest starts with `sha256:`. If the signing identity changes, the releases page gives the new value for `--certificate-identity-regexp`.

    With cosign 3 or later, check the signatures and the provenance.

    ```bash
    (
      set -- \
        --certificate-identity-regexp '^https://github\.com/anthropics/(mcp-gateway|tunnel)/\.github/workflows/publish\.yml@refs/heads/main$' \
        --certificate-oidc-issuer https://token.actions.githubusercontent.com
      for REF in \
        us-docker.pkg.dev/anthropic-public-registry/charts/tunnel@<chart-digest> \
        us-docker.pkg.dev/anthropic-public-registry/images/tunnel-gateway@<gateway-digest> \
        us-docker.pkg.dev/anthropic-public-registry/images/tunnel-client@<client-digest>
      do
        cosign verify "$@" "$REF" > /dev/null &&
          cosign verify-attestation --type slsaprovenance1 "$@" "$REF" > /dev/null &&
          echo "Verified $REF" || exit 1
      done
    )
    ```

    Count the `Verified` lines:

    * **Three:** Deploy by these digests. To use a [private registry](https://platform.claude.com/docs/en/agents-and-tools/mcp-tunnels/claude-enterprise/configuration#use-your-own-registry), copy the release to it.
    * **Fewer:** Don’t deploy the release. Find the fix under [Verification fails](https://platform.claude.com/docs/en/agents-and-tools/mcp-tunnels/claude-enterprise/troubleshooting#verification-fails).
  </Step>

  <Step title="Save the forward proxy’s CA certificate">
    In an empty directory, save the certificate in PEM format as `forward-proxy-ca.crt`. Include no private key and no other CA.
  </Step>

  <Step title="Write the Dockerfile">
    In the same directory, create this file.

    ```dockerfile Dockerfile
    # check=skip=InvalidDefaultArgInFrom
    ARG IMAGE
    FROM ${IMAGE}
    COPY --chmod=644 forward-proxy-ca.crt /etc/ssl/certs/forward-proxy-ca.crt
    ```
  </Step>

  <Step title="Build and push the images">
    Copy only the commands that you need, and replace these values:

    * `linux/amd64`: The platform of your nodes or host
    * `<gateway-digest>` and `<client-digest>`: The digests that you verified
    * `registry.example.corp`: Your registry
    * `<chart-version>-1`: A new tag of your choice for each build

    ```bash
    docker build --platform linux/amd64 --build-arg IMAGE=us-docker.pkg.dev/anthropic-public-registry/images/tunnel-gateway@<gateway-digest> \
      -t registry.example.corp/tunnel-gateway:<chart-version>-1 . &&
      docker push registry.example.corp/tunnel-gateway:<chart-version>-1

    docker build --platform linux/amd64 --build-arg IMAGE=us-docker.pkg.dev/anthropic-public-registry/images/tunnel-client@<client-digest> \
      -t registry.example.corp/tunnel-client:<chart-version>-1 . &&
      docker push registry.example.corp/tunnel-client:<chart-version>-1
    ```
  </Step>

  <Step title="Pin your digests">
    If you haven’t written this install’s own files yet, record each image’s repository and digest, and skip the rest of this step.

    Point the deployment at each image that you built for the forward proxy, if any.

    <Tabs>
      <Tab title="Helm">
        In `values.yaml`, reuse the existing `gateway` and `tunnel` keys. Set `repository` and `digest` under each image’s key: `gateway.image` for `tunnel-gateway` and `tunnel.client.image` for `tunnel-client`.

        List a pull Secret under `imagePullSecrets`, and create it before you deploy. When you render the chart, check that the images have your digests.
      </Tab>

      <Tab title="Docker Compose">
        In `.env`, set `PROXY_IMAGE` for `tunnel-gateway` and `TUNNEL_CLIENT_IMAGE` for `tunnel-client`, each as `<repository>@<digest>`. Sign in to your registry on each host.
      </Tab>
    </Tabs>
  </Step>
</Steps>

## Configure the forward proxy

Ask your network team for the required [forward proxy settings](https://platform.claude.com/docs/en/agents-and-tools/mcp-tunnels/claude-enterprise/network-requirements#forward-proxy-settings). Every forward proxy must set no time or size limit on the connection.

If the stack is already running, also ask them to keep the direct route to Anthropic open until you [check that the tunnel client uses the forward proxy](https://platform.claude.com/docs/en/agents-and-tools/mcp-tunnels/claude-enterprise/forward-proxy#check-the-forward-proxy).

## Continue the deployment

To continue the deployment, use the first case that applies to this install:

| Case | What to do |
| ----- | ----- |
| **A failed setup** | [Run setup again](https://platform.claude.com/docs/en/agents-and-tools/mcp-tunnels/claude-enterprise/repairs#run-setup-again). As soon as setup passes, continue with the following sections. |
| **A new install that you started with the steps to add a cluster or host** | Continue [Add a cluster](https://platform.claude.com/docs/en/agents-and-tools/mcp-tunnels/claude-enterprise/several-installs#add-a-cluster) or [Add a host](https://platform.claude.com/docs/en/agents-and-tools/mcp-tunnels/claude-enterprise/several-installs#add-a-host) from where you stopped, so you’re done here. |
| **A new install** | Follow [Set up with Helm](https://platform.claude.com/docs/en/agents-and-tools/mcp-tunnels/claude-enterprise/setup) or [Set up with Docker Compose](https://platform.claude.com/docs/en/agents-and-tools/mcp-tunnels/claude-enterprise/setup-docker-compose) from its start or, if you already started it, from where you stopped. That page covers the rest, including revoking any setup token as soon as setup passes, so you’re done here. |
| **A running stack** | [Apply the change](https://platform.claude.com/docs/en/agents-and-tools/mcp-tunnels/claude-enterprise/apply-a-change#apply-a-change). Then, continue with the following sections. |

If your install has [another install name](https://platform.claude.com/docs/en/agents-and-tools/mcp-tunnels/claude-enterprise/configuration#use-another-name), use it in place of `mcp-tunnel` in the following commands.

### Revoke the setup token

Revoke any setup token as soon as setup passes, and check the tunnel’s CAs. On Docker Compose, skip the Secret and its command.

A running install doesn’t need the token. If you stored one for this install, first delete its Secret, which doesn’t revoke the token. Leave that install’s `certificates.setupTokenSecret` value in place, because later upgrades and syncs work without the Secret.

```bash
kubectl -n mcp-tunnel delete secret tunnel-setup
```

If no setup token was created for the tunnel, skip the following steps.

<Warning>
  Until the setup token is revoked or expires, its holder can add or revoke a CA on the tunnel.
</Warning>

To revoke a setup token and check the tunnel’s CAs, do these steps once for each token:

<Steps>
  <Step title="Revoke the token">
    If the token isn’t revoked yet, ask an Owner to revoke it under **Setup tokens** on the tunnel’s page.
  </Step>

  <Step title="Print the CA fingerprints">
    [Print the CA fingerprint](https://platform.claude.com/docs/en/agents-and-tools/mcp-tunnels/claude-enterprise/check-a-tunnel#print-the-ca-fingerprint) of each install of the tunnel, including stopped ones and any that share a cluster or host. Use each install’s own name and cluster context on Helm or its own deployment directory on Docker Compose. An added host uses its first host’s CA.
  </Step>

  <Step title="Compare the fingerprints with the tunnel’s page">
    Ask the Owner to compare the fingerprints with **Certificates** on the tunnel’s page, because revoking the token doesn’t remove a CA that it added. Don’t expect a forward proxy’s CA among them.
  </Step>
</Steps>

If nobody can account for a listed CA, work with an Owner to follow [Revoke an unused certificate](https://platform.claude.com/docs/en/agents-and-tools/mcp-tunnels/claude-enterprise/repairs#revoke-an-unused-certificate), which first rules out an old CA that an install still serves. If the CA is still unexplained after that check, also [respond to a compromised MCP tunnel](https://platform.claude.com/docs/en/agents-and-tools/mcp-tunnels/claude-enterprise/respond-to-a-compromise), even if the Owner revoked it.

### Finish what failed

After a failed setup, finish the install or procedure that failed, and then finish the rest of the repair that you followed.

### Check that the tunnel client uses the forward proxy

A tunnel client without the forward proxy’s address connects directly to Anthropic. It passes the [connection checks in Verify](https://platform.claude.com/docs/en/agents-and-tools/mcp-tunnels/claude-enterprise/forward-proxy#verify), but it loses its connection when the egress policy or your network team closes the direct route. Keep that route open until this check passes.

Run the tunnel client’s `doctor` command, which shows how the client connects to Anthropic.

<Tabs>
  <Tab title="Helm">
    Wait until the rollout ends and `kubectl -n mcp-tunnel get pods -l app.kubernetes.io/component=gateway` shows no old pod.

    Then, run this command on each pod in that list. Replace `<pod>` with the pod’s name.

    ```bash
    kubectl -n mcp-tunnel exec <pod> -c tunnel-client -- \
      /tunnel-client doctor --config /etc/tunnel-client/config/tunnel-client-config.yaml
    ```
  </Tab>

  <Tab title="Docker Compose">
    Run this command in the deployment directory.

    ```bash
    docker compose exec tunnel-client /tunnel-client doctor --config /etc/tunnel-client/config.yaml
    ```
  </Tab>
</Tabs>

The check passes when each of the two `relay.anthropic.com` hostnames has a `path` line that names the forward proxy and an `auth` line that starts with `OK`. The `path` lines start with `SKIP`, because the `auth` check tests the connection. If the check doesn’t pass, stop, fix the cause, and run the command again:

* **A hostname has no `path` line that names the forward proxy:** [Set the forward proxy’s address](https://platform.claude.com/docs/en/agents-and-tools/mcp-tunnels/claude-enterprise/forward-proxy#set-the-address) for the tunnel client. On Helm, it goes under `tunnel.client.extraEnv`. Remove any `NO_PROXY` entry that matches the hostname. Then, [apply the change](https://platform.claude.com/docs/en/agents-and-tools/mcp-tunnels/claude-enterprise/apply-a-change#apply-a-change).
* **An `auth` line starts with `FAIL`:** Run the command again first, because a deployment at Anthropic can cause a brief failure. If it fails again, check the address and the [forward proxy settings](https://platform.claude.com/docs/en/agents-and-tools/mcp-tunnels/claude-enterprise/network-requirements#forward-proxy-settings), and look up the message in [Tunnel client errors](https://platform.claude.com/docs/en/agents-and-tools/mcp-tunnels/claude-enterprise/troubleshooting#tunnel-client-connection).

### Finish the egress policy on a running stack

If you added the forward proxy under `mcpServers` in the chart’s egress policy, make a second change, which removes the pods’ direct route to Anthropic. Make it only after the check shows that each pod [uses the forward proxy](https://platform.claude.com/docs/en/agents-and-tools/mcp-tunnels/claude-enterprise/forward-proxy#check-the-forward-proxy):

<Steps>
  <Step title="Point the Anthropic rule at the forward proxy">
    In `values.yaml`, give `networkPolicy.egress.anthropic` the forward proxy’s IP ranges and port.
  </Step>

  <Step title="Remove the temporary entry">
    Remove only the forward proxy from `networkPolicy.egress.mcpServers`.
  </Step>

  <Step title="Apply the change">
    [Apply the change](https://platform.claude.com/docs/en/agents-and-tools/mcp-tunnels/claude-enterprise/apply-a-change#apply-a-change) to the running tunnel stack.
  </Step>
</Steps>

## Verify

Search the tunnel client’s log for `relay authenticated`, which shows that Anthropic accepted the [connect token](https://platform.claude.com/docs/en/agents-and-tools/mcp-tunnels/claude-enterprise/limits#tunnel-credentials).

<Tabs>
  <Tab title="Helm">
    ```bash
    kubectl -n mcp-tunnel get pods -l app.kubernetes.io/component=gateway
    kubectl -n mcp-tunnel logs -l app.kubernetes.io/component=gateway -c tunnel-client --prefix --tail=-1 |
      grep -E "relay authenticated|at capacity"
    ```

    Each pod shows `2/2` under `READY`, the `relay authenticated` lines list your route names, and no `at capacity` line appears.
  </Tab>

  <Tab title="Docker Compose">
    Run this command in the deployment directory.

    ```bash
    docker compose logs tunnel-client | grep -E "relay authenticated|at capacity"
    ```

    The `relay authenticated` lines list your route names, and no `at capacity` line appears.
  </Tab>
</Tabs>

If your output differs, find your case in [Check the connection](https://platform.claude.com/docs/en/agents-and-tools/mcp-tunnels/claude-enterprise/check-a-tunnel#check-the-connection). Then, [test the tunnel with a tool call](https://platform.claude.com/docs/en/agents-and-tools/mcp-tunnels/claude-enterprise/check-a-tunnel#test-the-tunnel-with-a-tool-call).

## Reference

<CardGroup cols={2}>
  <Card title="Configuration" icon="settings" href="https://platform.claude.com/docs/en/agents-and-tools/mcp-tunnels/claude-enterprise/configuration">
    Proxy settings and chart values.
  </Card>

  <Card title="Network requirements" icon="link" href="https://platform.claude.com/docs/en/agents-and-tools/mcp-tunnels/claude-enterprise/network-requirements">
    Hostnames, ports, and forward proxy settings.
  </Card>

  <Card title="Limits and credentials" icon="list" href="https://platform.claude.com/docs/en/agents-and-tools/mcp-tunnels/claude-enterprise/limits">
    Credential lifetimes and maximums.
  </Card>

  <Card title="Security model" icon="shield" href="https://platform.claude.com/docs/en/agents-and-tools/mcp-tunnels/claude-enterprise/security">
    What a tunnel protects and what remains.
  </Card>
</CardGroup>