---
title: Set up an MCP tunnel in Claude Enterprise with Docker Compose
url: https://platform.claude.com/docs/en/agents-and-tools/mcp-tunnels/claude-enterprise/setup-docker-compose
description: Create a tunnel in claude.ai, deploy the tunnel stack on a Linux host with Docker Compose, and add your MCP servers as connectors.
---

You, the engineer, deploy the [tunnel stack](https://platform.claude.com/docs/en/agents-and-tools/mcp-tunnels/claude-enterprise/overview#how-it-works) on a Linux host. An Owner (Owner or Primary Owner) does the steps in claude.ai. Run the commands in bash or zsh. For Kubernetes, [set up the tunnel with Helm](https://platform.claude.com/docs/en/agents-and-tools/mcp-tunnels/claude-enterprise/setup) instead.

If you already have a research preview tunnel in claude.ai, first read [Upgrading from research preview](https://platform.claude.com/docs/en/agents-and-tools/mcp-tunnels/claude-enterprise/migration#upgrading-from-research-preview). The page for such a tunnel shows a **Beta** badge or **Beta token**, or has no **Connect tokens** section.

## Prerequisites

You need the following for the deployment:

* A Linux host or VM with Docker Compose 2.24 or later
* A user with access to Docker and `sudo`
* [cosign 3 or later](https://docs.sigstore.dev/cosign/system_config/installation/)
* OpenSSL 3

You also need the following in your organization and its network:

* [Access to MCP tunnels](https://platform.claude.com/docs/en/agents-and-tools/mcp-tunnels/claude-enterprise/overview#get-access), which you request from your Anthropic account team
* The Enterprise plan, an Owner, and a location in one of the [supported regions](https://platform.claude.com/docs/en/api/supported-regions)
* API key creation turned on, because an Owner [can’t create the tunnel’s tokens](https://platform.claude.com/docs/en/agents-and-tools/mcp-tunnels/claude-enterprise/troubleshooting#creating-tunnel-tokens-is-turned-off-for-this-organization) without it
* If you have an [IP allowlist](https://platform.claude.com/docs/en/agents-and-tools/mcp-tunnels/claude-enterprise/network-requirements#ip-allowlist), the egress address of the deployment or its forward proxy, added by an Owner
* A firewall that allows DNS and [outbound connections](https://platform.claude.com/docs/en/agents-and-tools/mcp-tunnels/claude-enterprise/network-requirements#outbound-connections) on TCP 443 to the required hostnames

Your MCP servers must use the Streamable HTTP transport, [require OAuth](https://platform.claude.com/docs/en/agents-and-tools/mcp-tunnels/claude-enterprise/security#require-authentication), and fit the [limits for MCP servers](https://platform.claude.com/docs/en/agents-and-tools/mcp-tunnels/claude-enterprise/limits#limits-to-design-for).

If your network has a forward proxy, first [set up the forward proxy](https://platform.claude.com/docs/en/agents-and-tools/mcp-tunnels/claude-enterprise/forward-proxy). Skip that if you already did it for this install, or if you’re following [Add a host](https://platform.claude.com/docs/en/agents-and-tools/mcp-tunnels/claude-enterprise/several-installs#add-a-host), which copies the first host’s files.

## Choose who creates the certificates

The stack’s proxy (`mcp-proxy`) needs a server certificate from a certificate authority (CA) that the tunnel trusts. The stack’s setup component can create both and add the CA with an Owner’s setup token through the [tunnel certificate API](https://platform.claude.com/docs/en/agents-and-tools/mcp-tunnels/claude-enterprise/limits#tunnel-certificate-api), which is in beta.

Choose the first option that fits, and tell the Owner whether you need a setup token.

| Option | Use when | Trade-off |
| ----- | ----- | ----- |
| Your own server certificate | The CA key must stay out of the deployment | You create a dedicated CA, and you issue and renew the certificate |
| Your own CA | The deployment can’t have a setup token or access to `api.anthropic.com` | You create the CA, and its key is in the deployment |
| Setup token | Neither of the others fits | The CA key is in the deployment |

The first two options are [your own certificates](https://platform.claude.com/docs/en/agents-and-tools/mcp-tunnels/claude-enterprise/certificates).

## Create a tunnel and its tokens

If you only need one more host beside a running Docker Compose install, [add a host](https://platform.claude.com/docs/en/agents-and-tools/mcp-tunnels/claude-enterprise/several-installs#add-a-host) instead of following this page.

For another install of an existing tunnel, the Owner opens that tunnel’s page in place of step 1 and names the new connect token for this install.

After your organization has [access to MCP tunnels](https://platform.claude.com/docs/en/agents-and-tools/mcp-tunnels/claude-enterprise/overview#get-access), an Owner creates the tunnel and its tokens with these steps:

<Steps>
  <Step title="Create the tunnel">
    In claude.ai, go to [**Organization settings > Tunnels**](https://claude.ai/admin-settings/tunnels) and click **Create tunnel**. Enter a name, which can’t be changed later.
  </Step>

  <Step title="Create a connect token">
    <Warning>
      Any tunnel client that connects with this token can receive any request for the tunnel.
    </Warning>

    On the tunnel’s page, under **Connect tokens**, click **Create connect token**. Enter a name and select a lifetime under **Expires in**. Copy the token, which is shown once, and record when it expires to [track expiry dates](https://platform.claude.com/docs/en/agents-and-tools/mcp-tunnels/claude-enterprise/maintain#track-expiry-dates).
  </Step>

  <Step title="Copy the ID and the domain">
    Copy the **Tunnel ID**, which starts with `tnl_`, and the **Domain**, which looks like `abc123.tunnel.anthropic.com`.
  </Step>

  <Step title="Create a setup token">
    <Warning>
      A setup token’s holder can add or revoke a CA on the tunnel.
    </Warning>

    Skip this step if the engineer uses their own certificates.

    Under **Setup tokens**, click **Create setup token** and enter a name. The token expires after 1 day unless you select 7 days under **Expires in**. Copy the token, which is shown once.
  </Step>

  <Step title="Hand over the values">
    Give the engineer the ID and the domain, and send the tokens through your organization’s secrets manager.
  </Step>
</Steps>

## Verify the release

If you built images for a forward proxy on a release different from the one that you verify here, [build the images again](https://platform.claude.com/docs/en/agents-and-tools/mcp-tunnels/claude-enterprise/forward-proxy#add-the-ca-to-the-images) on this one.

Anthropic’s release workflow signs the Helm chart and both images, `tunnel-gateway` (the proxy) and `tunnel-client`. Helm, Argo CD, and Docker don’t check these signatures, so check them before each install or upgrade.

Take the chart version and the three digests from [MCP tunnel releases](https://platform.claude.com/docs/en/agents-and-tools/mcp-tunnels/claude-enterprise/releases), not from the registry, because older signed releases also pass the signature check. Use the version and digests in place of the placeholders in each command, here and in later steps. Each digest starts with `sha256:`. If the signing identity changes, the releases page gives the new value for `--certificate-identity-regexp`.

With cosign 3 or later, check the signatures and the provenance.

```bash
(
  set -- \
    --certificate-identity-regexp '^https://github\.com/anthropics/(mcp-gateway|tunnel)/\.github/workflows/publish\.yml@refs/heads/main$' \
    --certificate-oidc-issuer https://token.actions.githubusercontent.com
  for REF in \
    us-docker.pkg.dev/anthropic-public-registry/charts/tunnel@<chart-digest> \
    us-docker.pkg.dev/anthropic-public-registry/images/tunnel-gateway@<gateway-digest> \
    us-docker.pkg.dev/anthropic-public-registry/images/tunnel-client@<client-digest>
  do
    cosign verify "$@" "$REF" > /dev/null &&
      cosign verify-attestation --type slsaprovenance1 "$@" "$REF" > /dev/null &&
      echo "Verified $REF" || exit 1
  done
)
```

Count the `Verified` lines:

* **Three:** Deploy by these digests. To use a [private registry](https://platform.claude.com/docs/en/agents-and-tools/mcp-tunnels/claude-enterprise/configuration#use-your-own-registry), copy the release to it.
* **Fewer:** Don’t deploy the release. Find the fix under [Verification fails](https://platform.claude.com/docs/en/agents-and-tools/mcp-tunnels/claude-enterprise/troubleshooting#verification-fails).

## Write the deployment files

These steps give you a reference deployment, and you are responsible for adapting it to your organization’s security requirements.

For more hosts, set up the first one here, and then [add a host](https://platform.claude.com/docs/en/agents-and-tools/mcp-tunnels/claude-enterprise/several-installs#add-a-host).

### Prepare the deployment directory

For another install of an existing tunnel, use the same tunnel ID and domain. For any install, if you copied the release to a private registry, use your copies’ addresses in `PROXY_IMAGE` and `TUNNEL_CLIENT_IMAGE`.

<Warning>
  If the host already runs a tunnel stack from a directory named `mcp-tunnel`, use another [install name](https://platform.claude.com/docs/en/agents-and-tools/mcp-tunnels/claude-enterprise/configuration#use-another-name). The same name replaces that stack’s containers and can overwrite its files.
</Warning>

Create the directory and its `.env` file with your tunnel ID, tunnel domain, and image digests.

```bash
mkdir -p mcp-tunnel/config && cd mcp-tunnel
cat > .env <<'EOF'
TUNNEL_ID=tnl_01...
TUNNEL_DOMAIN=abc123.tunnel.anthropic.com
PROXY_IMAGE=us-docker.pkg.dev/anthropic-public-registry/images/tunnel-gateway@<gateway-digest>
TUNNEL_CLIENT_IMAGE=us-docker.pkg.dev/anthropic-public-registry/images/tunnel-client@<client-digest>
EOF
sudo install -d -m 0700 -o 65532 -g 65532 data
```

Run the remaining commands from this directory.

Ask an Owner to compare the tunnel ID and domain in `values.yaml` (Helm) or `.env` (Docker Compose) with the tunnel’s page, because the setup component can’t detect a wrong domain.

### Write docker-compose.yaml

<Warning>
  The proxy doesn’t authenticate its caller, so any process that can reach it can reach your MCP servers.
</Warning>

Keep other processes away from the proxy:

* Keep the Compose file free of `ports` entries.
* Keep other containers off the Docker network that Compose creates.
* Limit who can run processes on the host.

Create the Compose file.

```bash
cat > docker-compose.yaml <<'EOF'
x-hardening: &hardening
  user: "65532:65532"
  read_only: true
  security_opt:
    - no-new-privileges:true
  cap_drop:
    - ALL
  logging:
    options:
      max-size: "10m"
      max-file: "3"

services:
  setup:
    <<: *hardening
    image: ${PROXY_IMAGE:?}
    entrypoint: ["/setup"]
    command:
      - init
      - --api-url=https://api.anthropic.com
      - --output=dir:/data
      - --transport=relay
      - --tunnel-id=${TUNNEL_ID:?}
      - --tunnel-domain=${TUNNEL_DOMAIN:?}
      - --skip-token
      - --register-ca
    volumes:
      - ./data:/data
    profiles: ["setup"]

  mcp-proxy:
    <<: *hardening
    image: ${PROXY_IMAGE:?}
    command: ["-config=/etc/mcp-gateway/config.yaml", "-tunnel-domain=${TUNNEL_DOMAIN:?}"]
    # Only these files: the proxy must not read the CA key or the connect token.
    volumes:
      - {type: bind, source: ./config/mcp-proxy.yaml, target: /etc/mcp-gateway/config.yaml, read_only: true, bind: {create_host_path: false}}
      - {type: bind, source: ./data/tls.crt, target: /data/tls.crt, read_only: true, bind: {create_host_path: false}}
      - {type: bind, source: ./data/tls.key, target: /data/tls.key, read_only: true, bind: {create_host_path: false}}
    restart: unless-stopped
    # Longer than shutdown_timeout in the proxy config
    stop_grace_period: 35s

  tunnel-client:
    <<: *hardening
    image: ${TUNNEL_CLIENT_IMAGE:?}
    command: ["connect", "--config=/etc/tunnel-client/config.yaml"]
    environment:
      TUNNEL_ID: ${TUNNEL_ID:?}
    # Compose stops the client before the proxy, and restarts it with the proxy.
    depends_on:
      mcp-proxy: {condition: service_started, restart: true}
    volumes:
      - {type: bind, source: ./config/tunnel-client.yaml, target: /etc/tunnel-client/config.yaml, read_only: true, bind: {create_host_path: false}}
      - {type: bind, source: ./data/connect-token, target: /etc/tunnel-client/connect-token, read_only: true, bind: {create_host_path: false}}
    restart: unless-stopped
    # Longer than drain_timeout in the client config
    stop_grace_period: 70s
EOF
```

### Add forward proxy values

Skip this section unless your network has a forward proxy.

<Steps>
  <Step title="Prepare the forward proxy’s address">
    Give the setup component and the tunnel client the forward proxy’s address in the `HTTPS_PROXY` environment variable:

    * Start the address with `http://`.
    * Don’t set `HTTP_PROXY`. You need no `NO_PROXY`, because only connections to Anthropic use the forward proxy.
    * If the forward proxy requires credentials, prefer a rule that lets the stack through without them.
  </Step>

  <Step title="Add the address to the Compose file">
    In `docker-compose.yaml`, add a line such as `HTTPS_PROXY: http://proxy.example.corp:3128` under `environment` for each of these services:

    * **`tunnel-client`:** Use its existing `environment` key.
    * **`setup`:** Add an `environment` key. If you deleted this service to use your own server certificate, skip it.
  </Step>

  <Step title="Use any images that you built">
    Point the deployment at each image that you built for the forward proxy, if any.

    In `.env`, set `PROXY_IMAGE` for `tunnel-gateway` and `TUNNEL_CLIENT_IMAGE` for `tunnel-client`, each as `<repository>@<digest>`. Sign in to your registry on each host.
  </Step>
</Steps>

### Write the proxy and client configs

The tunnel stack needs at least one [route to a server](https://platform.claude.com/docs/en/agents-and-tools/mcp-tunnels/claude-enterprise/overview#how-it-works). Each route follows these rules:

* **Name:** Use lowercase letters, digits, and hyphens.
* **Internal URL:** Use the form `scheme://host:port` with no path. An `https://` URL also needs `include_system_cas` or a mounted `ca_file` from the [proxy settings](https://platform.claude.com/docs/en/agents-and-tools/mcp-tunnels/claude-enterprise/configuration#proxy-settings).
* **Server:** Route only to MCP servers that [require OAuth](https://platform.claude.com/docs/en/agents-and-tools/mcp-tunnels/claude-enterprise/security#require-authentication) and, if sign-in needs it, to their authorization server. That server needs a route for [OAuth sign-in through a tunnel](https://platform.claude.com/docs/en/agents-and-tools/mcp-tunnels/claude-enterprise/oauth) if it’s inside your network or its source-IP allowlist blocks Anthropic.

For another install of an existing tunnel, use the same routes.

From the deployment directory, create the config files with these edits:

* Replace `docs` and `search` with your routes. List each one twice: under `routes` in the proxy config and by name under `servers` in the tunnel client config.
* To protect against server-side request forgery, set `upstream.allowed_ips` to the narrowest ranges that cover the servers that you route to.
* Leave `${TUNNEL_ID}` as written.

```bash
cat > config/mcp-proxy.yaml <<'EOF'
listen_addr: ":8080"
log_level: info
shutdown_timeout: 30s
# The proxy then refuses unknown keys in this file.
local_tunnel_client: true
tls:
  cert_file: /data/tls.crt
  key_file: /data/tls.key
routes:
  docs: http://docs-mcp.example.corp:8080
  search: http://10.0.12.7:9000
upstream:
  allowed_ips:
    - 10.0.0.0/8
EOF

cat > config/tunnel-client.yaml <<'EOF'
relay:
  tunnel_id: ${TUNNEL_ID}
  token_file: /etc/tunnel-client/connect-token
proxy:
  url: http://mcp-proxy:8080
  allow_non_loopback: true
drain_timeout: 60s
servers:
  - name: docs
  - name: search
EOF

chmod 644 config/*.yaml
```

## Set up the certificates

If you use your own certificates and the tunnel already has a setup token, first [revoke the setup token](https://platform.claude.com/docs/en/agents-and-tools/mcp-tunnels/claude-enterprise/setup-docker-compose#revoke-the-setup-token) and check the tunnel’s CAs. Then, return here, and skip that step when you reach it.

<Tabs>
  <Tab title="Setup token">
    From the deployment directory, run the setup component, which writes its CA and the proxy’s server certificate to `data/` and keeps a CA that it finds there. Paste the setup token at the prompt.

    ```bash
    (
      printf 'Setup token: '; read -rs API_TOKEN; echo
      export API_TOKEN
      docker compose run --rm -T -e API_TOKEN setup </dev/null
    )
    ```

    The log ends with `init completed successfully`.

    If setup fails, keep `data/`, correct the [setup error](https://platform.claude.com/docs/en/agents-and-tools/mcp-tunnels/claude-enterprise/troubleshooting#setup-errors), and run the command again.
  </Tab>

  <Tab title="Your own CA">
    The CA lasts 5 years, and you [replace your own CA](https://platform.claude.com/docs/en/agents-and-tools/mcp-tunnels/claude-enterprise/replace-the-ca#replace-your-own-ca) more than 90 days before it expires.

    Reuse a CA that you already created for this option if it’s active on the tunnel and setup hasn’t refused it, as when several clusters share it. In that case, use its files (`ca.crt` and `ca.key`) and skip the first two steps.

    <Steps>
      <Step title="Create the CA">
        <Warning>
          Keep your company CA out of the deployment. Anyone who can read the namespace’s Secrets (Kubernetes) or `data/` (Docker Compose) can read the CA key.
        </Warning>

        In a new, empty directory, create a CA for this tunnel only.

        ```bash
        (umask 077; openssl req -x509 -newkey ec -pkeyopt ec_paramgen_curve:secp384r1 \
          -pkeyopt ec_param_enc:named_curve -nodes -sha384 -days 1825 -keyout ca.key -out ca.crt \
          -config <(printf '%s\n' '[req]' prompt=no distinguished_name=dn x509_extensions=ca \
            '[dn]' 'CN=MCP Tunnel CA' '[ca]' basicConstraints=critical,CA:TRUE,pathlen:0 \
            keyUsage=critical,keyCertSign,cRLSign subjectKeyIdentifier=hash))
        ```
      </Step>

      <Step title="Add the CA to the tunnel">
        With an Owner, [add the CA to the tunnel](https://platform.claude.com/docs/en/agents-and-tools/mcp-tunnels/claude-enterprise/manage-your-certificates#add-a-ca-to-the-tunnel).
      </Step>

      <Step title="Point the setup component at the CA">
        In `docker-compose.yaml`, replace the `--register-ca` line with this one.

        ```yaml docker-compose.yaml
              - --ca-dir=/data/own-ca
        ```
      </Step>

      <Step title="Copy the CA and run setup">
        From the deployment directory, copy the CA into `data/` and run setup.

        ```bash
        sudo install -d -m 0700 -o 65532 -g 65532 data/own-ca &&
          sudo install -m 0400 -o 65532 -g 65532 /path/to/ca.crt /path/to/ca.key data/own-ca/ &&
          docker compose run --rm -T setup
        ```

        The log ends with `init completed successfully`. If it doesn’t, correct the [setup error](https://platform.claude.com/docs/en/agents-and-tools/mcp-tunnels/claude-enterprise/troubleshooting#setup-errors).
      </Step>

      <Step title="Secure the CA key">
        Move the CA’s `ca.key` from the directory where you created it to your secrets manager. If you reused a CA, delete your working copy of `ca.key`.

        Keep the copy in `data/own-ca`, which setup reads.
      </Step>
    </Steps>
  </Tab>

  <Tab title="Your own server certificate">
    The deployment runs no setup component and no renewal job, so [renew your server certificate](https://platform.claude.com/docs/en/agents-and-tools/mcp-tunnels/claude-enterprise/manage-your-certificates#renew-your-server-certificate) before it expires.

    <Warning>
      Dedicate the CA to the tunnel. Anyone who holds a connect token can impersonate your proxy if they can get a certificate for your tunnel domain from your CA.
    </Warning>

    If you already created a CA for this option and it’s active on the tunnel, use its `ca.crt` and skip steps 1 and 3, because a new CA takes one of the tunnel’s two places.

    Create and check the certificates before you deploy:

    <Steps>
      <Step title="Create the CA">
        In your certificate system, create a self-signed root CA that meets all the [CA certificate requirements](https://platform.claude.com/docs/en/agents-and-tools/mcp-tunnels/claude-enterprise/certificate-requirements#ca-certificate-requirements). Save its certificate as `ca.crt`.
      </Step>

      <Step title="Issue the server certificate">
        Directly from that CA, issue `tls.crt` and `tls.key` that meet all the [server certificate requirements](https://platform.claude.com/docs/en/agents-and-tools/mcp-tunnels/claude-enterprise/certificate-requirements#server-certificate-requirements). With the domain from the tunnel’s page, name one of these:

        * The wildcard `*.<your-tunnel-domain>`
        * Each route’s hostname, such as `docs.abc123.tunnel.anthropic.com`
      </Step>

      <Step title="Add the CA to the tunnel">
        With an Owner, [add the CA to the tunnel](https://platform.claude.com/docs/en/agents-and-tools/mcp-tunnels/claude-enterprise/manage-your-certificates#add-a-ca-to-the-tunnel).
      </Step>

      <Step title="Check the server certificate">
        [Check the server certificate](https://platform.claude.com/docs/en/agents-and-tools/mcp-tunnels/claude-enterprise/manage-your-certificates#check-a-server-certificate), and continue only if it passes.
      </Step>

      <Step title="Remove the setup component">
        Delete the `setup` service from `docker-compose.yaml`.
      </Step>

      <Step title="Give the certificate to the proxy">
        From the deployment directory, copy the certificate and its key into `data/`.

        ```bash
        sudo install -m 0600 -o 65532 -g 65532 /path/to/tls.crt /path/to/tls.key data/
        ```
      </Step>
    </Steps>
  </Tab>
</Tabs>

### Revoke the setup token

With the **Setup token** option, revoke the token as soon as setup passes. A running install and its renewals don’t need it.

If no setup token was created for the tunnel, skip the following steps.

<Warning>
  Until the setup token is revoked or expires, its holder can add or revoke a CA on the tunnel.
</Warning>

To revoke a setup token and check the tunnel’s CAs, do these steps once for each token:

<Steps>
  <Step title="Revoke the token">
    If the token isn’t revoked yet, ask an Owner to revoke it under **Setup tokens** on the tunnel’s page.
  </Step>

  <Step title="Print the CA fingerprints">
    [Print the CA fingerprint](https://platform.claude.com/docs/en/agents-and-tools/mcp-tunnels/claude-enterprise/check-a-tunnel#print-the-ca-fingerprint) of each install of the tunnel, including stopped ones and any that share a cluster or host. Use each install’s own name and cluster context on Helm or its own deployment directory on Docker Compose. An added host uses its first host’s CA.
  </Step>

  <Step title="Compare the fingerprints with the tunnel’s page">
    Ask the Owner to compare the fingerprints with **Certificates** on the tunnel’s page, because revoking the token doesn’t remove a CA that it added. Don’t expect a forward proxy’s CA among them.
  </Step>
</Steps>

If nobody can account for a listed CA, work with an Owner to follow [Revoke an unused certificate](https://platform.claude.com/docs/en/agents-and-tools/mcp-tunnels/claude-enterprise/repairs#revoke-an-unused-certificate), which first rules out an old CA that an install still serves. If the CA is still unexplained after that check, also [respond to a compromised MCP tunnel](https://platform.claude.com/docs/en/agents-and-tools/mcp-tunnels/claude-enterprise/respond-to-a-compromise), even if the Owner revoked it.

## Start the stack

From the deployment directory, store the connect token in `data/connect-token`.

```bash
(
  sudo -v && printf 'Connect token: ' && read -rs TOKEN; echo
  [ -n "$TOKEN" ] && printf %s "$TOKEN" |
    sudo install -m 0400 -o 65532 -g 65532 /dev/stdin data/connect-token &&
    sudo ls -l data/connect-token
)
```

The listing shows the current time and a size above zero.

Then, start the stack.

```bash
docker compose up -d
```

### Schedule certificate renewal

Skip this section only if you use your own server certificate.

A daily command [renews the server certificate](https://platform.claude.com/docs/en/agents-and-tools/mcp-tunnels/claude-enterprise/maintain#renew-the-server-certificate), which lasts 90 days, when 30 days or less remain. To test and schedule the command, follow these steps:

<Steps>
  <Step title="Test the command">
    Put the deployment directory’s path in this command and run it once.

    ```bash
    cd /path/to/mcp-tunnel && docker compose run --rm -T setup renew-cert --output=dir:/data --renew-before=720h
    ```

    On a new install, the log shows `server certificate not yet due for renewal; skipping`.
  </Step>

  <Step title="Schedule the command">
    Schedule the command daily as a user with access to Docker, for example with cron, and alert when it fails.
  </Step>
</Steps>

### Protect the data directory

The `data/` directory holds the TLS key, the connect token, and, unless you use your own server certificate, the CA key. Protect it with your file-permission and encryption-at-rest controls. Treat access to Docker as root access, and keep an encrypted backup. Renew the backup after each new CA or token.

### Check the connection

Search the tunnel client’s log for `relay authenticated`, which shows that Anthropic accepted the [connect token](https://platform.claude.com/docs/en/agents-and-tools/mcp-tunnels/claude-enterprise/limits#tunnel-credentials).

```bash
docker compose logs tunnel-client | grep -E "relay authenticated|at capacity"
```

The `relay authenticated` lines list your route names, and no `at capacity` line appears.

If your output differs, find your case in [Check an MCP tunnel](https://platform.claude.com/docs/en/agents-and-tools/mcp-tunnels/claude-enterprise/check-a-tunnel#check-the-connection). Only the tool call in [Verify the tunnel](https://platform.claude.com/docs/en/agents-and-tools/mcp-tunnels/claude-enterprise/setup-docker-compose#verify) proves that the domain and the certificate are correct.

## Add your servers as connectors

For another install of an existing tunnel, skip each server that already has a connector.

Each MCP server needs one custom connector. Its URL joins the route name, the tunnel domain from the tunnel’s page, and the server’s path, as in `https://docs.abc123.tunnel.anthropic.com/mcp`.

If the OAuth authorization server is inside your network or its source-IP allowlist blocks Anthropic, first find its case:

* **No route on the tunnel:** [Set up OAuth sign-in](https://platform.claude.com/docs/en/agents-and-tools/mcp-tunnels/claude-enterprise/oauth) in place of the following steps.
* **A route and no [split metadata](https://platform.claude.com/docs/en/agents-and-tools/mcp-tunnels/claude-enterprise/oauth#publish-split-metadata):** [Set the Tunnel OAuth configuration](https://platform.claude.com/docs/en/agents-and-tools/mcp-tunnels/claude-enterprise/oauth#set-the-tunnel-oauth-configuration) in place of the following steps.
* **A route and split metadata:** Check that `authorization_servers` in this MCP server’s `/.well-known/oauth-protected-resource` lists that route’s hostname, or sign-in can fail. If it does, continue. If it doesn’t, edit that document as step 4 of [Publish split metadata](https://platform.claude.com/docs/en/agents-and-tools/mcp-tunnels/claude-enterprise/oauth#publish-split-metadata) shows.

Give an Owner the connector URL, the [authentication settings](https://claude.com/docs/connectors/custom/add-unlisted#choose-authentication-settings) to choose, and any OAuth client ID. To add the connector, the Owner then follows these steps:

<Steps>
  <Step title="Start a custom connector">
    In claude.ai, go to **Organization settings > Connectors** and click **Add** or **Add connector**. Select the custom connector option. If the dialog asks for a type, select **Web**.
  </Step>

  <Step title="Enter the URL, name, and authentication settings">
    Enter the connector URL, check or enter the name, and then choose the authentication settings.
  </Step>

  <Step title="Add the connector">
    Leave **Tunnel OAuth configuration** off and click **Add**.
  </Step>
</Steps>

## Verify

For another install of an existing tunnel, repeat the test until the `mcp-proxy` log of this install shows `request completed` with status `200` or `202`.

Test the tunnel with a member of your organization. The member finds the connector in their connector settings in claude.ai and clicks **Connect** to sign in, as [Add a connector by URL](https://claude.com/docs/connectors/custom/add-unlisted#add-a-connector-by-url) describes. Then, the member asks Claude to use one of the connector’s tools.

Within 2 minutes of the call, run the following command.

```bash
docker compose logs --since 2m mcp-proxy | grep "request completed"
```

Find the line with the connector’s hostname in `request_host`. Your MCP server’s response is in `status`:

* **`200` or `202` at the time of the request:** The tunnel works.
* **`401` before sign-in:** This is normal.
* **No line or another status for the call:** [Find where the request failed](https://platform.claude.com/docs/en/agents-and-tools/mcp-tunnels/claude-enterprise/check-a-tunnel#find-where-a-request-failed).

With several clusters or hosts, read the log on each, and repeat the call until each one shows a new line, unless your procedure names the install to test.

## Clean up

Only when you don’t need the tunnel anymore, [remove the tunnel](https://platform.claude.com/docs/en/agents-and-tools/mcp-tunnels/claude-enterprise/remove-a-tunnel).

## More on MCP tunnels

<CardGroup cols={2}>
  <Card title="How MCP tunnels work" icon="link" href="https://platform.claude.com/docs/en/agents-and-tools/mcp-tunnels/claude-enterprise/overview">
    Get access and follow a request’s path.
  </Card>

  <Card title="Set up with Helm" icon="rocket" href="https://platform.claude.com/docs/en/agents-and-tools/mcp-tunnels/claude-enterprise/setup">
    Deploy on Kubernetes and test a tool call.
  </Card>

  <Card title="Migration" icon="code" href="https://platform.claude.com/docs/en/agents-and-tools/mcp-tunnels/claude-enterprise/migration">
    Upgrade a release or leave research preview.
  </Card>

  <Card title="Troubleshooting" icon="tool" href="https://platform.claude.com/docs/en/agents-and-tools/mcp-tunnels/claude-enterprise/troubleshooting">
    Match a symptom or an error to its fix.
  </Card>
</CardGroup>

## Reference

<CardGroup cols={2}>
  <Card title="Configuration" icon="settings" href="https://platform.claude.com/docs/en/agents-and-tools/mcp-tunnels/claude-enterprise/configuration">
    Proxy settings and chart values.
  </Card>

  <Card title="Network requirements" icon="link" href="https://platform.claude.com/docs/en/agents-and-tools/mcp-tunnels/claude-enterprise/network-requirements">
    Hostnames, ports, and forward proxy settings.
  </Card>

  <Card title="Limits and credentials" icon="list" href="https://platform.claude.com/docs/en/agents-and-tools/mcp-tunnels/claude-enterprise/limits">
    Credential lifetimes and maximums.
  </Card>

  <Card title="Security model" icon="shield" href="https://platform.claude.com/docs/en/agents-and-tools/mcp-tunnels/claude-enterprise/security">
    What a tunnel protects and what remains.
  </Card>

  <Card title="Setup repairs" icon="tool" href="https://platform.claude.com/docs/en/agents-and-tools/mcp-tunnels/claude-enterprise/repairs">
    Run setup again or revoke an unused CA.
  </Card>

  <Card title="Releases" icon="list" href="https://platform.claude.com/docs/en/agents-and-tools/mcp-tunnels/claude-enterprise/releases">
    Versions and digests.
  </Card>

  <Card title="Wrong domain or ID" icon="tool" href="https://platform.claude.com/docs/en/agents-and-tools/mcp-tunnels/claude-enterprise/correct-a-domain-or-id">
    Correct the value that setup stored.
  </Card>

  <Card title="Certificate requirements" icon="lock" href="https://platform.claude.com/docs/en/agents-and-tools/mcp-tunnels/claude-enterprise/certificate-requirements">
    Rules for your CA and server certificate.
  </Card>
</CardGroup>