---
title: Set up an MCP tunnel in Claude Enterprise with Helm
url: https://platform.claude.com/docs/en/agents-and-tools/mcp-tunnels/claude-enterprise/setup
description: Create a tunnel in claude.ai, deploy the tunnel stack to Kubernetes with Helm, Argo CD, or kubectl, and add your MCP servers as connectors.
---

You, the engineer, deploy the [tunnel stack](https://platform.claude.com/docs/en/agents-and-tools/mcp-tunnels/claude-enterprise/overview#how-it-works) with Helm, Argo CD, `kubectl apply`, or Kustomize. An Owner (Owner or Primary Owner) does the steps in claude.ai. Run the commands in bash or zsh. For a Linux host, [set up the tunnel with Docker Compose](https://platform.claude.com/docs/en/agents-and-tools/mcp-tunnels/claude-enterprise/setup-docker-compose) instead.

If you already have a research preview tunnel in claude.ai, first read [Upgrading from research preview](https://platform.claude.com/docs/en/agents-and-tools/mcp-tunnels/claude-enterprise/migration#upgrading-from-research-preview). The page for such a tunnel shows a **Beta** badge or **Beta token**, or has no **Connect tokens** section.

## Prerequisites

You need the following for the deployment:

* A Kubernetes cluster with room for three pods that each request 1 CPU and 1 GiB of memory (two run, and a rollout adds one)
* `kubectl` and Helm 3.19 or later
* [cosign 3 or later](https://docs.sigstore.dev/cosign/system_config/installation/)
* OpenSSL 3

You also need the following in your organization and its network:

* [Access to MCP tunnels](https://platform.claude.com/docs/en/agents-and-tools/mcp-tunnels/claude-enterprise/overview#get-access), which you request from your Anthropic account team
* The Enterprise plan, an Owner, and a location in one of the [supported regions](https://platform.claude.com/docs/en/api/supported-regions)
* API key creation turned on, because an Owner [can’t create the tunnel’s tokens](https://platform.claude.com/docs/en/agents-and-tools/mcp-tunnels/claude-enterprise/troubleshooting#creating-tunnel-tokens-is-turned-off-for-this-organization) without it
* If you have an [IP allowlist](https://platform.claude.com/docs/en/agents-and-tools/mcp-tunnels/claude-enterprise/network-requirements#ip-allowlist), the egress address of the deployment or its forward proxy, added by an Owner
* A firewall that allows DNS and [outbound connections](https://platform.claude.com/docs/en/agents-and-tools/mcp-tunnels/claude-enterprise/network-requirements#outbound-connections) on TCP 443 to the required hostnames

Your MCP servers must use the Streamable HTTP transport, [require OAuth](https://platform.claude.com/docs/en/agents-and-tools/mcp-tunnels/claude-enterprise/security#require-authentication), and fit the [limits for MCP servers](https://platform.claude.com/docs/en/agents-and-tools/mcp-tunnels/claude-enterprise/limits#limits-to-design-for).

If your network has a forward proxy, first [set up the forward proxy](https://platform.claude.com/docs/en/agents-and-tools/mcp-tunnels/claude-enterprise/forward-proxy). Skip that if you already did it for this install, or if you’re following [Add a host](https://platform.claude.com/docs/en/agents-and-tools/mcp-tunnels/claude-enterprise/several-installs#add-a-host), which copies the first host’s files.

## Choose who creates the certificates

The stack’s proxy (`mcp-proxy`) needs a server certificate from a certificate authority (CA) that the tunnel trusts. The stack’s setup component can create both and add the CA with an Owner’s setup token through the [tunnel certificate API](https://platform.claude.com/docs/en/agents-and-tools/mcp-tunnels/claude-enterprise/limits#tunnel-certificate-api), which is in beta.

`kubectl apply` and Kustomize need **Your own server certificate**. If several clusters share one CA, you need one of the first two options.

Choose the first option that fits, and tell the Owner whether you need a setup token.

| Option | Use when | Trade-off |
| ----- | ----- | ----- |
| Your own server certificate | The CA key must stay out of the deployment | You create a dedicated CA, and you issue and renew the certificate |
| Your own CA | The deployment can’t have a setup token or access to `api.anthropic.com` | You create the CA, and its key is in the deployment |
| Setup token | Neither of the others fits | The CA key is in the deployment |

The first two options are [your own certificates](https://platform.claude.com/docs/en/agents-and-tools/mcp-tunnels/claude-enterprise/certificates).

## Create a tunnel and its tokens

For another install of an existing tunnel, the Owner opens that tunnel’s page in place of step 1 and names the new connect token for this install.

After your organization has [access to MCP tunnels](https://platform.claude.com/docs/en/agents-and-tools/mcp-tunnels/claude-enterprise/overview#get-access), an Owner creates the tunnel and its tokens with these steps:

<Steps>
  <Step title="Create the tunnel">
    In claude.ai, go to [**Organization settings > Tunnels**](https://claude.ai/admin-settings/tunnels) and click **Create tunnel**. Enter a name, which can’t be changed later.
  </Step>

  <Step title="Create a connect token">
    <Warning>
      Any tunnel client that connects with this token can receive any request for the tunnel.
    </Warning>

    On the tunnel’s page, under **Connect tokens**, click **Create connect token**. Enter a name and select a lifetime under **Expires in**. Copy the token, which is shown once, and record when it expires to [track expiry dates](https://platform.claude.com/docs/en/agents-and-tools/mcp-tunnels/claude-enterprise/maintain#track-expiry-dates).
  </Step>

  <Step title="Copy the ID and the domain">
    Copy the **Tunnel ID**, which starts with `tnl_`, and the **Domain**, which looks like `abc123.tunnel.anthropic.com`.
  </Step>

  <Step title="Create a setup token">
    <Warning>
      A setup token’s holder can add or revoke a CA on the tunnel.
    </Warning>

    Skip this step if the engineer uses their own certificates.

    Under **Setup tokens**, click **Create setup token** and enter a name. The token expires after 1 day unless you select 7 days under **Expires in**. Copy the token, which is shown once.
  </Step>

  <Step title="Hand over the values">
    Give the engineer the ID and the domain, and send the tokens through your organization’s secrets manager.
  </Step>
</Steps>

## Verify the release

If you built images for a forward proxy on a release different from the one that you verify here, [build the images again](https://platform.claude.com/docs/en/agents-and-tools/mcp-tunnels/claude-enterprise/forward-proxy#add-the-ca-to-the-images) on this one.

Anthropic’s release workflow signs the Helm chart and both images, `tunnel-gateway` (the proxy) and `tunnel-client`. Helm, Argo CD, and Docker don’t check these signatures, so check them before each install or upgrade.

Take the chart version and the three digests from [MCP tunnel releases](https://platform.claude.com/docs/en/agents-and-tools/mcp-tunnels/claude-enterprise/releases), not from the registry, because older signed releases also pass the signature check. Use the version and digests in place of the placeholders in each command, here and in later steps. Each digest starts with `sha256:`. If the signing identity changes, the releases page gives the new value for `--certificate-identity-regexp`.

With cosign 3 or later, check the signatures and the provenance.

```bash
(
  set -- \
    --certificate-identity-regexp '^https://github\.com/anthropics/(mcp-gateway|tunnel)/\.github/workflows/publish\.yml@refs/heads/main$' \
    --certificate-oidc-issuer https://token.actions.githubusercontent.com
  for REF in \
    us-docker.pkg.dev/anthropic-public-registry/charts/tunnel@<chart-digest> \
    us-docker.pkg.dev/anthropic-public-registry/images/tunnel-gateway@<gateway-digest> \
    us-docker.pkg.dev/anthropic-public-registry/images/tunnel-client@<client-digest>
  do
    cosign verify "$@" "$REF" > /dev/null &&
      cosign verify-attestation --type slsaprovenance1 "$@" "$REF" > /dev/null &&
      echo "Verified $REF" || exit 1
  done
)
```

Count the `Verified` lines:

* **Three:** Deploy by these digests. To use a [private registry](https://platform.claude.com/docs/en/agents-and-tools/mcp-tunnels/claude-enterprise/configuration#use-your-own-registry), copy the release to it.
* **Fewer:** Don’t deploy the release. Find the fix under [Verification fails](https://platform.claude.com/docs/en/agents-and-tools/mcp-tunnels/claude-enterprise/troubleshooting#verification-fails).

## Prepare the install

For [several clusters or hosts](https://platform.claude.com/docs/en/agents-and-tools/mcp-tunnels/claude-enterprise/several-installs), set up the first one here, and start each later one from that page. Each pod runs the tunnel client and the proxy, and the chart calls both the pods and the proxy `gateway`.

### Write values.yaml

<Warning>
  The proxy doesn’t authenticate its caller, so any process that can reach it can reach your MCP servers.

  The chart’s NetworkPolicy blocks all ingress to the pods only if your cluster’s network plugin enforces it, so check that it does.
</Warning>

The tunnel stack needs at least one [route to a server](https://platform.claude.com/docs/en/agents-and-tools/mcp-tunnels/claude-enterprise/overview#how-it-works). Each route follows these rules:

* **Name:** Use lowercase letters, digits, and hyphens.
* **Internal URL:** Use the form `scheme://host:port` with no path. An `https://` URL also needs `include_system_cas` or a mounted `ca_file` from the [proxy settings](https://platform.claude.com/docs/en/agents-and-tools/mcp-tunnels/claude-enterprise/configuration#proxy-settings).
* **Server:** Route only to MCP servers that [require OAuth](https://platform.claude.com/docs/en/agents-and-tools/mcp-tunnels/claude-enterprise/security#require-authentication) and, if sign-in needs it, to their authorization server. That server needs a route for [OAuth sign-in through a tunnel](https://platform.claude.com/docs/en/agents-and-tools/mcp-tunnels/claude-enterprise/oauth) if it’s inside your network or its source-IP allowlist blocks Anthropic.

To write `values.yaml`, follow these steps:

<Steps>
  <Step title="Choose a directory">
    If you keep an existing install, work in a new directory, so that it keeps its files.
  </Step>

  <Step title="Create the file">
    Create `values.yaml` with your tunnel ID, tunnel domain, and routes. It holds no token.

    For another install of an existing tunnel, use the same ID, domain, and routes, and add a `gateway.replicaCount` (2 by default) that keeps all installs at three tunnel clients at most.

    ```yaml values.yaml
    tunnel:
      id: tnl_01...
      domain: abc123.tunnel.anthropic.com
      connectTokenSecret: tunnel-connect
    certificates:
      setupTokenSecret: tunnel-setup
    gateway:
      config:
        routes:
          docs: http://docs-mcp.example.corp:8080
          search: http://10.0.12.7:9000
    ```
  </Step>

  <Step title="Limit the addresses that the proxy can reach">
    Beside `routes`, add an `upstream` key with an `allowed_ips` list under it, which replaces the [default private ranges](https://platform.claude.com/docs/en/agents-and-tools/mcp-tunnels/claude-enterprise/configuration#proxy-settings). To protect against server-side request forgery, list the narrowest IPv4 ranges that cover the servers that you route to.
  </Step>

  <Step title="Check the ID and the domain">
    Ask an Owner to compare the tunnel ID and domain in `values.yaml` (Helm) or `.env` (Docker Compose) with the tunnel’s page, because the setup component can’t detect a wrong domain.
  </Step>

  <Step title="Add other chart values">
    Add any [Helm chart values](https://platform.claude.com/docs/en/agents-and-tools/mcp-tunnels/claude-enterprise/configuration#helm-chart-values) that you need for tainted nodes, restricted egress, or a private registry.
  </Step>
</Steps>

### Add forward proxy values

Skip this section unless your network has a forward proxy.

<Steps>
  <Step title="Prepare the forward proxy’s address">
    Give the setup component and the tunnel client the forward proxy’s address in the `HTTPS_PROXY` environment variable:

    * Start the address with `http://`.
    * Don’t set `HTTP_PROXY`. You need no `NO_PROXY`, because only connections to Anthropic use the forward proxy.
    * If the forward proxy requires credentials, prefer a rule that lets the stack through without them.
  </Step>

  <Step title="Merge the values">
    Merge the following values into `values.yaml`, and reuse existing keys, such as `tunnel`. Keep credentials out of the address, because the pod spec and the Helm history store it.

    Leave out `networkPolicy` unless you use the [chart’s egress policy](https://platform.claude.com/docs/en/agents-and-tools/mcp-tunnels/claude-enterprise/configuration#egress-policy). If you do, list your own MCP servers, including those in the release’s namespace, because the first `mcpServers` entry ends the default rule that allows pods there.

    With that policy, also give `anthropic` the forward proxy’s IP ranges and port, as in the sample.

    ```yaml values.yaml
    setup:
      extraEnv:
        - {name: HTTPS_PROXY, value: "http://proxy.example.corp:3128"}
    tunnel:
      client:
        extraEnv:
          - {name: HTTPS_PROXY, value: "http://proxy.example.corp:3128"}
    networkPolicy:
      egress:
        enabled: true
        anthropic: {port: 3128, cidrs: [10.20.0.15/32]}
        mcpServers:
          - {labels: {app: docs-mcp}, namespace: docs, port: 8080}
          - {cidr: 10.0.12.7/32, port: 9000}
    ```
  </Step>

  <Step title="Use any images that you built">
    Point the deployment at each image that you built for the forward proxy, if any.

    In `values.yaml`, reuse the existing `gateway` and `tunnel` keys. Set `repository` and `digest` under each image’s key: `gateway.image` for `tunnel-gateway` and `tunnel.client.image` for `tunnel-client`.

    List a pull Secret under `imagePullSecrets`, and create it before you deploy. When you render the chart, check that the images have your digests.
  </Step>
</Steps>

### Store the connect token

These steps name the install `mcp-tunnel`. Leave any existing install as it is, because reusing its name can replace the running stack. Choose another [install name](https://platform.claude.com/docs/en/agents-and-tools/mcp-tunnels/claude-enterprise/configuration#use-another-name) that contains `mcp-tunnel` in these cases:

* A tunnel stack already runs in the `mcp-tunnel` namespace.
* With Argo CD, an Application or an earlier install’s namespace already has that name, unless you [reuse your files after a compromise](https://platform.claude.com/docs/en/agents-and-tools/mcp-tunnels/claude-enterprise/respond-to-a-compromise#if-you-reuse-your-files).
* You want a different release name.

For this install only, use that name in each step and command, including as the namespace and on linked pages.

Create a dedicated namespace and the connect token’s Secret, and paste the token at the prompt.

```bash
kubectl create namespace mcp-tunnel
(
  printf 'Connect token: '; read -rs TOKEN; echo
  [ -n "$TOKEN" ] && printf %s "$TOKEN" |
    kubectl -n mcp-tunnel create secret generic tunnel-connect \
      --from-file=connect-token=/dev/stdin
)
```

`kubectl` prints `secret/tunnel-connect created`.

If you reuse the namespace of a removed install, `kubectl` reports an `AlreadyExists` error for the namespace. That error is harmless only if `kubectl -n mcp-tunnel get secrets` shows no Secret of that install from before this step. Setup keeps a CA that it finds there. If the list shows one, use another [install name](https://platform.claude.com/docs/en/agents-and-tools/mcp-tunnels/claude-enterprise/configuration#use-another-name) and repeat this step. If this step created `tunnel-connect` in the old namespace, delete that Secret.

### Set up the certificates

If you use your own certificates and the tunnel already has a setup token, first [revoke the setup token](https://platform.claude.com/docs/en/agents-and-tools/mcp-tunnels/claude-enterprise/setup#revoke-the-setup-token) and check the tunnel’s CAs. Then, return here, and skip that step when you reach it.

<Tabs>
  <Tab title="Setup token">
    The install first runs the setup component, which stores its CA and the server certificate in the `mcp-tunnel` Secret. Anyone who can read the namespace’s Secrets can read the CA key.

    Create the setup token’s Secret, and paste the token at the prompt.

    ```bash
    kubectl -n mcp-tunnel delete secret tunnel-setup --ignore-not-found
    (
      printf 'Setup token: '; read -rs TOKEN; echo
      [ -n "$TOKEN" ] && printf %s "$TOKEN" |
        kubectl -n mcp-tunnel create secret generic tunnel-setup \
          --from-file=setup-token=/dev/stdin
    )
    ```

    `kubectl` prints `secret/tunnel-setup created`.
  </Tab>

  <Tab title="Your own CA">
    Reuse a CA that you already created for this option if it’s active on the tunnel and setup hasn’t refused it, as when several clusters share it. In that case, use its files (`ca.crt` and `ca.key`) and skip the first two steps.

    <Steps>
      <Step title="Create the CA">
        <Warning>
          Keep your company CA out of the deployment. Anyone who can read the namespace’s Secrets (Kubernetes) or `data/` (Docker Compose) can read the CA key.
        </Warning>

        In a new, empty directory, create a CA for this tunnel only.

        ```bash
        (umask 077; openssl req -x509 -newkey ec -pkeyopt ec_paramgen_curve:secp384r1 \
          -pkeyopt ec_param_enc:named_curve -nodes -sha384 -days 1825 -keyout ca.key -out ca.crt \
          -config <(printf '%s\n' '[req]' prompt=no distinguished_name=dn x509_extensions=ca \
            '[dn]' 'CN=MCP Tunnel CA' '[ca]' basicConstraints=critical,CA:TRUE,pathlen:0 \
            keyUsage=critical,keyCertSign,cRLSign subjectKeyIdentifier=hash))
        ```
      </Step>

      <Step title="Add the CA to the tunnel">
        With an Owner, [add the CA to the tunnel](https://platform.claude.com/docs/en/agents-and-tools/mcp-tunnels/claude-enterprise/manage-your-certificates#add-a-ca-to-the-tunnel).
      </Step>

      <Step title="Give the CA to the setup component">
        In `values.yaml`, replace the `certificates` block with this one.

        ```yaml values.yaml
        certificates:
          caSecret: tunnel-ca
        ```

        From the directory that holds the `ca.crt` and `ca.key` to deploy, create the CA’s Secret.

        ```bash
        kubectl -n mcp-tunnel create secret generic tunnel-ca \
          --from-file=ca.crt --from-file=ca.key
        ```
      </Step>

      <Step title="Secure the CA key">
        Move the CA’s `ca.key` from the directory where you created it to your secrets manager. If you reused a CA, delete your working copy of `ca.key`.
      </Step>
    </Steps>

    The CA lasts 5 years, and you [replace your own CA](https://platform.claude.com/docs/en/agents-and-tools/mcp-tunnels/claude-enterprise/replace-the-ca#replace-your-own-ca) more than 90 days before it expires.
  </Tab>

  <Tab title="Your own server certificate">
    The deployment runs no setup component and no renewal job, so [renew your server certificate](https://platform.claude.com/docs/en/agents-and-tools/mcp-tunnels/claude-enterprise/manage-your-certificates#renew-your-server-certificate) before it expires.

    <Warning>
      Dedicate the CA to the tunnel. Anyone who holds a connect token can impersonate your proxy if they can get a certificate for your tunnel domain from your CA.
    </Warning>

    If you already created a CA for this option and it’s active on the tunnel, use its `ca.crt` and skip steps 1 and 3, because a new CA takes one of the tunnel’s two places.

    Create and check the certificates before you deploy:

    <Steps>
      <Step title="Create the CA">
        In your certificate system, create a self-signed root CA that meets all the [CA certificate requirements](https://platform.claude.com/docs/en/agents-and-tools/mcp-tunnels/claude-enterprise/certificate-requirements#ca-certificate-requirements). Save its certificate as `ca.crt`.
      </Step>

      <Step title="Issue the server certificate">
        Directly from that CA, issue `tls.crt` and `tls.key` that meet all the [server certificate requirements](https://platform.claude.com/docs/en/agents-and-tools/mcp-tunnels/claude-enterprise/certificate-requirements#server-certificate-requirements). With the domain from the tunnel’s page, name one of these:

        * The wildcard `*.<your-tunnel-domain>`
        * Each route’s hostname, such as `docs.abc123.tunnel.anthropic.com`
      </Step>

      <Step title="Add the CA to the tunnel">
        With an Owner, [add the CA to the tunnel](https://platform.claude.com/docs/en/agents-and-tools/mcp-tunnels/claude-enterprise/manage-your-certificates#add-a-ca-to-the-tunnel).
      </Step>

      <Step title="Check the server certificate">
        [Check the server certificate](https://platform.claude.com/docs/en/agents-and-tools/mcp-tunnels/claude-enterprise/manage-your-certificates#check-a-server-certificate), and continue only if it passes.
      </Step>

      <Step title="Give the certificate to the proxy">
        In `values.yaml`, replace the `certificates` block with this one.

        ```yaml values.yaml
        certificates:
          serverCertSecret: tunnel-tls
        ```

        From the directory that holds the certificate and its key, create that Secret.

        ```bash
        kubectl -n mcp-tunnel create secret generic tunnel-tls \
          --from-file=tls.crt --from-file=tls.key
        ```
      </Step>
    </Steps>
  </Tab>
</Tabs>

## Deploy the chart

These steps give you a reference deployment, and you are responsible for adapting it to your organization’s security requirements.

### Review the rendered manifests

From the directory that holds `values.yaml`, render the chart to `rendered.yaml` with the chart version and digest that you verified.

```bash
helm template mcp-tunnel \
  oci://us-docker.pkg.dev/anthropic-public-registry/charts/tunnel:<chart-version>@<chart-digest> \
  -n mcp-tunnel \
  -f values.yaml > rendered.yaml
```

Review `rendered.yaml`, and check that each `image` has a digest that you verified. An image that you built on a verified one for a forward proxy has your own digest.

### Install the chart

<Tabs>
  <Tab title="Helm">
    Keep `mcp-tunnel` in the release name. If a script supplies the digest, make the script stop on an empty value, because Helm then installs whichever chart the registry serves.

    ```bash
    helm install mcp-tunnel \
      oci://us-docker.pkg.dev/anthropic-public-registry/charts/tunnel:<chart-version>@<chart-digest> \
      -n mcp-tunnel \
      -f values.yaml &&
      kubectl -n mcp-tunnel rollout status deployment/mcp-tunnel
    ```

    If the install fails, find the fix under [Helm install fails with a hook error](https://platform.claude.com/docs/en/agents-and-tools/mcp-tunnels/claude-enterprise/troubleshooting#helm-install-fails-with-a-hook-error).
  </Tab>

  <Tab title="Argo CD">
    <Steps>
      <Step title="Create the Application">
        <Warning>
          Reusing the Application of a running tunnel stack replaces that stack.
        </Warning>

        Give the Application the install’s name from [Store the connect token](https://platform.claude.com/docs/en/agents-and-tools/mcp-tunnels/claude-enterprise/setup#store-the-connect-token), and set its destination to the namespace with that name.

        Keep the setup token’s Secret out of the Application’s manifests, because the setup component runs before Argo CD applies them. With your own CA, keep `tunnel-ca` out too, so that a prune can’t remove it.
      </Step>

      <Step title="Pin the chart that you verified">
        **Argo CD 3.1 or later:** Use this `oci://` source, and keep the chart digest in `targetRevision`. With a version there, Argo CD deploys whichever chart the registry serves.

        ```yaml
        source:
          repoURL: oci://us-docker.pkg.dev/anthropic-public-registry/charts/tunnel
          path: .
          targetRevision: <chart-digest>
        ```

        **Before Argo CD 3.1:** Use a source with a `chart` field, which accepts only a version. Copy the verified chart to a registry that you control and that has immutable tags, and set the exact version.
      </Step>

      <Step title="Add your values and sync">
        Add your values under `helm.valuesObject` in the `source` block. If you reuse values that set `setup.skip: true`, set it to `false` for this sync. Then, sync.

        If the sync fails, find the fix under [An Argo CD sync fails at setup](https://platform.claude.com/docs/en/agents-and-tools/mcp-tunnels/claude-enterprise/troubleshooting#an-argo-cd-sync-fails-at-setup).
      </Step>

      <Step title="Finish the deployment">
        With your own CA, set `setup.skip: true` after the first sync, and sync again. Without that value, later [setup runs on Argo CD](https://platform.claude.com/docs/en/agents-and-tools/mcp-tunnels/claude-enterprise/configuration#argo-cd) can give running pods a certificate that the tunnel doesn’t trust. Continue when the pods are Ready.
      </Step>
    </Steps>
  </Tab>

  <Tab title="kubectl apply">
    Apply `rendered.yaml` with `kubectl apply -f rendered.yaml` or Kustomize. Then, run `kubectl -n mcp-tunnel rollout status deployment/mcp-tunnel`.
  </Tab>
</Tabs>

If the pods don’t become Ready, find the fix under [A rollout doesn’t finish](https://platform.claude.com/docs/en/agents-and-tools/mcp-tunnels/claude-enterprise/troubleshooting#a-rollout-does-not-finish).

Record the chart version and digest beside `values.yaml`, because each later change needs them. Don’t delete these Secrets:

* `tunnel-connect`
* `tunnel-ca` or `tunnel-tls`, while `values.yaml` names it
* With a setup token or your own CA, `mcp-tunnel`, which holds the CA key that [renews the server certificate](https://platform.claude.com/docs/en/agents-and-tools/mcp-tunnels/claude-enterprise/maintain#renew-the-server-certificate)

### Revoke the setup token

With the **Setup token** option, revoke the token as soon as setup passes.

A running install doesn’t need the token. If you stored one for this install, first delete its Secret, which doesn’t revoke the token. Leave that install’s `certificates.setupTokenSecret` value in place, because later upgrades and syncs work without the Secret.

```bash
kubectl -n mcp-tunnel delete secret tunnel-setup
```

If no setup token was created for the tunnel, skip the following steps.

<Warning>
  Until the setup token is revoked or expires, its holder can add or revoke a CA on the tunnel.
</Warning>

To revoke a setup token and check the tunnel’s CAs, do these steps once for each token:

<Steps>
  <Step title="Revoke the token">
    If the token isn’t revoked yet, ask an Owner to revoke it under **Setup tokens** on the tunnel’s page.
  </Step>

  <Step title="Print the CA fingerprints">
    [Print the CA fingerprint](https://platform.claude.com/docs/en/agents-and-tools/mcp-tunnels/claude-enterprise/check-a-tunnel#print-the-ca-fingerprint) of each install of the tunnel, including stopped ones and any that share a cluster or host. Use each install’s own name and cluster context on Helm or its own deployment directory on Docker Compose. An added host uses its first host’s CA.
  </Step>

  <Step title="Compare the fingerprints with the tunnel’s page">
    Ask the Owner to compare the fingerprints with **Certificates** on the tunnel’s page, because revoking the token doesn’t remove a CA that it added. Don’t expect a forward proxy’s CA among them.
  </Step>
</Steps>

If nobody can account for a listed CA, work with an Owner to follow [Revoke an unused certificate](https://platform.claude.com/docs/en/agents-and-tools/mcp-tunnels/claude-enterprise/repairs#revoke-an-unused-certificate), which first rules out an old CA that an install still serves. If the CA is still unexplained after that check, also [respond to a compromised MCP tunnel](https://platform.claude.com/docs/en/agents-and-tools/mcp-tunnels/claude-enterprise/respond-to-a-compromise), even if the Owner revoked it.

### Check the connection

Search the tunnel client’s log for `relay authenticated`, which shows that Anthropic accepted the [connect token](https://platform.claude.com/docs/en/agents-and-tools/mcp-tunnels/claude-enterprise/limits#tunnel-credentials).

```bash
kubectl -n mcp-tunnel get pods -l app.kubernetes.io/component=gateway
kubectl -n mcp-tunnel logs -l app.kubernetes.io/component=gateway -c tunnel-client --prefix --tail=-1 |
  grep -E "relay authenticated|at capacity"
```

Each pod shows `2/2` under `READY`, the `relay authenticated` lines list your route names, and no `at capacity` line appears.

If your output differs, find your case in [Check an MCP tunnel](https://platform.claude.com/docs/en/agents-and-tools/mcp-tunnels/claude-enterprise/check-a-tunnel#check-the-connection). Only the tool call in [Verify the tunnel](https://platform.claude.com/docs/en/agents-and-tools/mcp-tunnels/claude-enterprise/setup#verify) proves that the domain and the certificate are correct.

## Add your servers as connectors

For another install of an existing tunnel, skip each server that already has a connector.

Each MCP server needs one custom connector. Its URL joins the route name, the tunnel domain from the tunnel’s page, and the server’s path, as in `https://docs.abc123.tunnel.anthropic.com/mcp`.

If the OAuth authorization server is inside your network or its source-IP allowlist blocks Anthropic, first find its case:

* **No route on the tunnel:** [Set up OAuth sign-in](https://platform.claude.com/docs/en/agents-and-tools/mcp-tunnels/claude-enterprise/oauth) in place of the following steps.
* **A route and no [split metadata](https://platform.claude.com/docs/en/agents-and-tools/mcp-tunnels/claude-enterprise/oauth#publish-split-metadata):** [Set the Tunnel OAuth configuration](https://platform.claude.com/docs/en/agents-and-tools/mcp-tunnels/claude-enterprise/oauth#set-the-tunnel-oauth-configuration) in place of the following steps.
* **A route and split metadata:** Check that `authorization_servers` in this MCP server’s `/.well-known/oauth-protected-resource` lists that route’s hostname, or sign-in can fail. If it does, continue. If it doesn’t, edit that document as step 4 of [Publish split metadata](https://platform.claude.com/docs/en/agents-and-tools/mcp-tunnels/claude-enterprise/oauth#publish-split-metadata) shows.

Give an Owner the connector URL, the [authentication settings](https://claude.com/docs/connectors/custom/add-unlisted#choose-authentication-settings) to choose, and any OAuth client ID. To add the connector, the Owner then follows these steps:

<Steps>
  <Step title="Start a custom connector">
    In claude.ai, go to **Organization settings > Connectors** and click **Add** or **Add connector**. Select the custom connector option. If the dialog asks for a type, select **Web**.
  </Step>

  <Step title="Enter the URL, name, and authentication settings">
    Enter the connector URL, check or enter the name, and then choose the authentication settings.
  </Step>

  <Step title="Add the connector">
    Leave **Tunnel OAuth configuration** off and click **Add**.
  </Step>
</Steps>

## Verify

For another install of an existing tunnel, repeat the test until the `mcp-proxy` log of this install shows `request completed` with status `200` or `202`.

Test the tunnel with a member of your organization. The member finds the connector in their connector settings in claude.ai and clicks **Connect** to sign in, as [Add a connector by URL](https://claude.com/docs/connectors/custom/add-unlisted#add-a-connector-by-url) describes. Then, the member asks Claude to use one of the connector’s tools.

Within 2 minutes of the call, run the following command.

```bash
kubectl -n mcp-tunnel logs -l app.kubernetes.io/component=gateway \
  -c mcp-proxy --prefix --tail=-1 --since=2m | grep "request completed"
```

Find the line with the connector’s hostname in `request_host`. Your MCP server’s response is in `status`:

* **`200` or `202` at the time of the request:** The tunnel works.
* **`401` before sign-in:** This is normal.
* **No line or another status for the call:** [Find where the request failed](https://platform.claude.com/docs/en/agents-and-tools/mcp-tunnels/claude-enterprise/check-a-tunnel#find-where-a-request-failed).

With several clusters or hosts, read the log on each, and repeat the call until each one shows a new line, unless your procedure names the install to test.

## Clean up

Only when you don’t need the tunnel anymore, [remove the tunnel](https://platform.claude.com/docs/en/agents-and-tools/mcp-tunnels/claude-enterprise/remove-a-tunnel).

## More on MCP tunnels

<CardGroup cols={2}>
  <Card title="How MCP tunnels work" icon="link" href="https://platform.claude.com/docs/en/agents-and-tools/mcp-tunnels/claude-enterprise/overview">
    Get access and follow a request’s path.
  </Card>

  <Card title="Set up with Docker Compose" icon="rocket" href="https://platform.claude.com/docs/en/agents-and-tools/mcp-tunnels/claude-enterprise/setup-docker-compose">
    Deploy on a Linux host and test a tool call.
  </Card>

  <Card title="Migration" icon="code" href="https://platform.claude.com/docs/en/agents-and-tools/mcp-tunnels/claude-enterprise/migration">
    Upgrade a release or leave research preview.
  </Card>

  <Card title="Troubleshooting" icon="tool" href="https://platform.claude.com/docs/en/agents-and-tools/mcp-tunnels/claude-enterprise/troubleshooting">
    Match a symptom or an error to its fix.
  </Card>
</CardGroup>

## Reference

<CardGroup cols={2}>
  <Card title="Configuration" icon="settings" href="https://platform.claude.com/docs/en/agents-and-tools/mcp-tunnels/claude-enterprise/configuration">
    Proxy settings and chart values.
  </Card>

  <Card title="Network requirements" icon="link" href="https://platform.claude.com/docs/en/agents-and-tools/mcp-tunnels/claude-enterprise/network-requirements">
    Hostnames, ports, and forward proxy settings.
  </Card>

  <Card title="Limits and credentials" icon="list" href="https://platform.claude.com/docs/en/agents-and-tools/mcp-tunnels/claude-enterprise/limits">
    Credential lifetimes and maximums.
  </Card>

  <Card title="Security model" icon="shield" href="https://platform.claude.com/docs/en/agents-and-tools/mcp-tunnels/claude-enterprise/security">
    What a tunnel protects and what remains.
  </Card>

  <Card title="Setup repairs" icon="tool" href="https://platform.claude.com/docs/en/agents-and-tools/mcp-tunnels/claude-enterprise/repairs">
    Run setup again or revoke an unused CA.
  </Card>

  <Card title="Releases" icon="list" href="https://platform.claude.com/docs/en/agents-and-tools/mcp-tunnels/claude-enterprise/releases">
    Versions and digests.
  </Card>

  <Card title="Wrong domain or ID" icon="tool" href="https://platform.claude.com/docs/en/agents-and-tools/mcp-tunnels/claude-enterprise/correct-a-domain-or-id">
    Correct the value that setup stored.
  </Card>

  <Card title="Certificate requirements" icon="lock" href="https://platform.claude.com/docs/en/agents-and-tools/mcp-tunnels/claude-enterprise/certificate-requirements">
    Rules for your CA and server certificate.
  </Card>
</CardGroup>