---
title: Add an MCP server to a tunnel in Claude Enterprise
url: https://platform.claude.com/docs/en/agents-and-tools/mcp-tunnels/claude-enterprise/add-a-server
description: Add a route for another MCP server to a running tunnel, and add the server as a custom connector.
---

To serve another MCP server, you add a route to your [tunnel stack](https://platform.claude.com/docs/en/agents-and-tools/mcp-tunnels/claude-enterprise/overview#how-it-works), and an Owner (Owner or Primary Owner) adds a connector in claude.ai. If the server has a route but no connector, only [add the connector](https://platform.claude.com/docs/en/agents-and-tools/mcp-tunnels/claude-enterprise/add-a-server#add-the-connector).

If you already have a research preview tunnel in claude.ai, first read [Upgrading from research preview](https://platform.claude.com/docs/en/agents-and-tools/mcp-tunnels/claude-enterprise/migration#upgrading-from-research-preview). The page for such a tunnel shows a **Beta** badge or **Beta token**, or has no **Connect tokens** section.

## Add the route

The tunnel stack needs at least one [route to a server](https://platform.claude.com/docs/en/agents-and-tools/mcp-tunnels/claude-enterprise/overview#how-it-works). Each route follows these rules:

* **Name:** Use lowercase letters, digits, and hyphens.
* **Internal URL:** Use the form `scheme://host:port` with no path. An `https://` URL also needs `include_system_cas` or a mounted `ca_file` from the [proxy settings](https://platform.claude.com/docs/en/agents-and-tools/mcp-tunnels/claude-enterprise/configuration#proxy-settings).
* **Server:** Route only to MCP servers that [require OAuth](https://platform.claude.com/docs/en/agents-and-tools/mcp-tunnels/claude-enterprise/security#require-authentication) and, if sign-in needs it, to their authorization server. That server needs a route for [OAuth sign-in through a tunnel](https://platform.claude.com/docs/en/agents-and-tools/mcp-tunnels/claude-enterprise/oauth) if it’s inside your network or its source-IP allowlist blocks Anthropic.

With [more than 100 routes](https://platform.claude.com/docs/en/agents-and-tools/mcp-tunnels/claude-enterprise/limits#tunnel-limits), the tunnel client can’t connect, and none of its routes work.

To add the route, follow these steps on each cluster or host that runs the tunnel stack. With Argo CD, turn off automated sync for these steps.

<Steps>
  <Step title="Check the proxy’s server certificate">
    A wildcard certificate, such as the one from the setup component, covers the route’s new hostname. With any other kind, [renew your server certificate](https://platform.claude.com/docs/en/agents-and-tools/mcp-tunnels/claude-enterprise/manage-your-certificates#renew-your-server-certificate) with one that also covers it.
  </Step>

  <Step title="Map the name to the server">
    The route is one line, as in `docs: http://docs-mcp.example.corp:8080`.

    <Warning>
      A route exposes each path on its internal host and port to Claude and to any process that can reach the proxy.
    </Warning>

    Add the route for your deployment:

    * **Helm, Argo CD, or `kubectl apply`:** Add it under `gateway.config.routes` in your chart values.
    * **Docker Compose:** Add it under `routes` in `config/mcp-proxy.yaml`, and add its name under `servers` in `config/tunnel-client.yaml`, as in `- name: docs`.
  </Step>

  <Step title="Check the proxy settings">
    All routes share the [proxy settings](https://platform.claude.com/docs/en/agents-and-tools/mcp-tunnels/claude-enterprise/configuration#proxy-settings), so keep what your other servers need. Reuse any existing `upstream` key, and read a dot as a nested key. Make each change that applies under `gateway.config` in your chart values, or in `config/mcp-proxy.yaml` on Docker Compose:

    | If the route uses | Change |
    | ----- | ----- |
    | `https://` with a public certificate authority (CA) or one that you added to the proxy’s image | Set `upstream.tls.include_system_cas` to `true`. |
    | `https://` with any other private CA | Set `upstream.tls.ca_file` to a bundle that holds this CA, mounted in the proxy’s container as the proxy settings show. Keep any CA that’s already in the bundle. |
    | An address outside the allowed ranges, by default the RFC 1918 private ranges | Add the narrowest range that covers it to `upstream.allowed_ips`. The list replaces the default, so include the ranges that your other servers use. |

    With the Helm chart’s [egress policy](https://platform.claude.com/docs/en/agents-and-tools/mcp-tunnels/claude-enterprise/configuration#egress-policy) on, the top-level value `networkPolicy.egress.mcpServers` also needs the server. The first entry ends the default rule that allows all pods in the release’s namespace, so if the list is empty, add your other servers too.
  </Step>

  <Step title="Apply the change">
    [Apply the change](https://platform.claude.com/docs/en/agents-and-tools/mcp-tunnels/claude-enterprise/apply-a-change#apply-a-change) to the running tunnel stack.
  </Step>
</Steps>

## Add the connector

Each MCP server needs one custom connector. Its URL joins the route name, the tunnel domain from the tunnel’s page, and the server’s path, as in `https://docs.abc123.tunnel.anthropic.com/mcp`.

If the OAuth authorization server is inside your network or its source-IP allowlist blocks Anthropic, first find its case:

* **No route on the tunnel:** [Set up OAuth sign-in](https://platform.claude.com/docs/en/agents-and-tools/mcp-tunnels/claude-enterprise/oauth) in place of the following steps.
* **A route and no [split metadata](https://platform.claude.com/docs/en/agents-and-tools/mcp-tunnels/claude-enterprise/oauth#publish-split-metadata):** [Set the Tunnel OAuth configuration](https://platform.claude.com/docs/en/agents-and-tools/mcp-tunnels/claude-enterprise/oauth#set-the-tunnel-oauth-configuration) in place of the following steps.
* **A route and split metadata:** Check that `authorization_servers` in this MCP server’s `/.well-known/oauth-protected-resource` lists that route’s hostname, or sign-in can fail. If it does, continue. If it doesn’t, edit that document as step 4 of [Publish split metadata](https://platform.claude.com/docs/en/agents-and-tools/mcp-tunnels/claude-enterprise/oauth#publish-split-metadata) shows.

Give an Owner the connector URL, the [authentication settings](https://claude.com/docs/connectors/custom/add-unlisted#choose-authentication-settings) to choose, and any OAuth client ID. To add the connector, the Owner then follows these steps:

<Steps>
  <Step title="Start a custom connector">
    In claude.ai, go to **Organization settings > Connectors** and click **Add** or **Add connector**. Select the custom connector option. If the dialog asks for a type, select **Web**.
  </Step>

  <Step title="Enter the URL, name, and authentication settings">
    Enter the connector URL, check or enter the name, and then choose the authentication settings.
  </Step>

  <Step title="Add the connector">
    Leave **Tunnel OAuth configuration** off and click **Add**.
  </Step>
</Steps>

To confirm that the route works, [test the tunnel with a tool call](https://platform.claude.com/docs/en/agents-and-tools/mcp-tunnels/claude-enterprise/check-a-tunnel#test-the-tunnel-with-a-tool-call).

## Reference

<CardGroup cols={2}>
  <Card title="Configuration" icon="settings" href="https://platform.claude.com/docs/en/agents-and-tools/mcp-tunnels/claude-enterprise/configuration">
    Proxy settings and chart values.
  </Card>

  <Card title="Network requirements" icon="link" href="https://platform.claude.com/docs/en/agents-and-tools/mcp-tunnels/claude-enterprise/network-requirements">
    Hostnames, ports, and forward proxy settings.
  </Card>

  <Card title="Limits and credentials" icon="list" href="https://platform.claude.com/docs/en/agents-and-tools/mcp-tunnels/claude-enterprise/limits">
    Credential lifetimes and maximums.
  </Card>

  <Card title="Security model" icon="shield" href="https://platform.claude.com/docs/en/agents-and-tools/mcp-tunnels/claude-enterprise/security">
    What a tunnel protects and what remains.
  </Card>
</CardGroup>