---
title: Apply a change to an MCP tunnel in Claude Enterprise
url: https://platform.claude.com/docs/en/agents-and-tools/mcp-tunnels/claude-enterprise/apply-a-change
description: Deploy edited values or config files to a running MCP tunnel, and avoid a gap on a single Docker Compose host.
---

Applying a change rolls out an edit to a running [tunnel stack](https://platform.claude.com/docs/en/agents-and-tools/mcp-tunnels/claude-enterprise/overview#how-it-works) with as few interrupted calls as possible.

## Deploy the change

If you already have a research preview tunnel in claude.ai, first read [Upgrading from research preview](https://platform.claude.com/docs/en/agents-and-tools/mcp-tunnels/claude-enterprise/migration#upgrading-from-research-preview). The page for such a tunnel shows a **Beta** badge or **Beta token**, or has no **Connect tokens** section.

For a new release, start at [Upgrade to a new release](https://platform.claude.com/docs/en/agents-and-tools/mcp-tunnels/claude-enterprise/migration#upgrade-to-a-new-release), which verifies and prepares the release before it sends you here.

<Warning>
  On Kubernetes, a change to the [egress policy](https://platform.claude.com/docs/en/agents-and-tools/mcp-tunnels/claude-enterprise/configuration#egress-policy) or another `networkPolicy` value applies to the running pods immediately. A wrong egress rule cuts their connections before any rollout check, so check the change first.
</Warning>

A stopping tunnel client takes no new requests and gives open calls up to 60 seconds to end.

Unless a step says otherwise, these rules apply:

* **Helm:** Commands use `values.yaml` and the name `mcp-tunnel`.
* **Docker Compose:** Commands run in the install’s deployment directory.
* **An install with [another install name](https://platform.claude.com/docs/en/agents-and-tools/mcp-tunnels/claude-enterprise/configuration#use-another-name):** Use that name in place of `mcp-tunnel` in each of its steps and commands, including on linked pages.
* **Argo CD or `kubectl apply` (including Kustomize):** Follow the Helm instructions wherever your tool has none of its own.

<Tabs>
  <Tab title="Helm">
    Make any edits in `values.yaml`, then upgrade with the chart version and digest that you recorded. Pass the complete file, because with `--reuse-values` Helm can keep a route that you deleted.

    ```bash
    helm upgrade mcp-tunnel \
      oci://us-docker.pkg.dev/anthropic-public-registry/charts/tunnel:<chart-version>@<chart-digest> \
      -n mcp-tunnel \
      -f values.yaml &&
      kubectl -n mcp-tunnel rollout status deployment/mcp-tunnel &&
      kubectl -n mcp-tunnel get pods -l app.kubernetes.io/component=gateway
    ```

    [Helm upgrade options](https://platform.claude.com/docs/en/agents-and-tools/mcp-tunnels/claude-enterprise/configuration#helm-upgrade-options) cover a lost digest and more time for open calls.
  </Tab>

  <Tab title="Argo CD">
    <Steps>
      <Step title="Edit the Application">
        Edit the values in the Application. For a new release, set the chart only after the upgrade’s checks pass:

        * **Argo CD 3.1 or later:** Set its digest in `targetRevision`.
        * **Earlier versions:** Copy the verified chart to a registry that you control and that has immutable tags, and set its exact version.
      </Step>

      <Step title="Sync the Application">
        Start a manual sync.
      </Step>

      <Step title="Watch the rollout">
        Run `kubectl -n mcp-tunnel rollout status deployment/mcp-tunnel`.

        Then, run `kubectl -n mcp-tunnel get pods -l app.kubernetes.io/component=gateway`.
      </Step>
    </Steps>
  </Tab>

  <Tab title="kubectl apply">
    <Steps>
      <Step title="Edit the values">
        Make any edits in `values.yaml`.
      </Step>

      <Step title="Render the chart">
        From the directory that holds `values.yaml`, render the chart to `rendered.yaml` with the chart version and digest that you verified.

        ```bash
        helm template mcp-tunnel \
          oci://us-docker.pkg.dev/anthropic-public-registry/charts/tunnel:<chart-version>@<chart-digest> \
          -n mcp-tunnel \
          -f values.yaml > rendered.yaml
        ```
      </Step>

      <Step title="Deploy the output">
        Run `kubectl apply -f rendered.yaml`, or use Kustomize.
      </Step>

      <Step title="Watch the rollout">
        Run `kubectl -n mcp-tunnel rollout status deployment/mcp-tunnel`.

        Then, run `kubectl -n mcp-tunnel get pods -l app.kubernetes.io/component=gateway`.
      </Step>
    </Steps>
  </Tab>

  <Tab title="Docker Compose">
    The host takes no new requests until the open calls end and the new tunnel client connects, unless you [apply the change with no gap](https://platform.claude.com/docs/en/agents-and-tools/mcp-tunnels/claude-enterprise/apply-a-change#apply-a-change-with-no-gap).

    <Steps>
      <Step title="Create both containers again">
        Make any edits in `config/`, then create the proxy and tunnel client containers again together, because a restart of the proxy alone can cut open calls.

        ```bash
        docker compose stop tunnel-client &&
          docker compose up -d --force-recreate mcp-proxy tunnel-client &&
          sleep 5 && docker compose logs mcp-proxy
        ```
      </Step>

      <Step title="Check the proxy’s log">
        Check that the proxy’s log in the output shows `mcp-proxy listening`. If it doesn’t, run `docker compose stop tunnel-client` so that this host takes no requests. Then, correct the error and repeat the full command in step 1.
      </Step>

      <Step title="Check the tunnel client’s log">
        Check that `docker compose logs tunnel-client` shows `relay authenticated` and no `at capacity` line. If it doesn’t, find the cause in [Tunnel client errors](https://platform.claude.com/docs/en/agents-and-tools/mcp-tunnels/claude-enterprise/troubleshooting#tunnel-client-connection).
      </Step>
    </Steps>
  </Tab>
</Tabs>

On Kubernetes, the change is complete when no old pod is left and each new pod is Ready (connected to Anthropic). If the new pods don’t become Ready, [correct what stalled the rollout](https://platform.claude.com/docs/en/agents-and-tools/mcp-tunnels/claude-enterprise/troubleshooting#a-rollout-does-not-finish) immediately, because the remaining old pods serve only until they restart.

After the change, [test the tunnel with a tool call](https://platform.claude.com/docs/en/agents-and-tools/mcp-tunnels/claude-enterprise/check-a-tunnel#test-the-tunnel-with-a-tool-call), unless another page’s steps sent you here.

## Apply a change with no gap on Docker Compose

To keep a single host serving, start a second Compose project from the same directory before you stop the first. All four conditions must hold:

* The tunnel is below its [tunnel client limit](https://platform.claude.com/docs/en/agents-and-tools/mcp-tunnels/claude-enterprise/limits#tunnel-limits).
* `docker-compose.yaml` has no service other than `setup`, `mcp-proxy`, and `tunnel-client`.
* The file has no `name`, `networks`, `ports`, `container_name`, or named volume.
* Your MCP servers don’t use the first project’s Docker network, because the new project gets its own.

Otherwise, [deploy the change](https://platform.claude.com/docs/en/agents-and-tools/mcp-tunnels/claude-enterprise/apply-a-change#apply-a-change) with a gap.

If a check in steps 2–4 fails, remove the new project with `docker compose -p "${NEW:?}" down` before you try again. Undo or correct the edit immediately, because the first project reads the same files when it restarts.

To move the host to a second Compose project without a gap, run all steps in one shell in the install’s deployment directory.

<Steps>
  <Step title="Make the change">
    Unless you already did, edit the files in `config/`. For new images, start at [Upgrade to a new release](https://platform.claude.com/docs/en/agents-and-tools/mcp-tunnels/claude-enterprise/migration#upgrade-to-a-new-release), which sets them before it sends you here.
  </Step>

  <Step title="Start the new proxy">
    Record the project names as `OLD` and `NEW`, and start the proxy.

    ```bash
    OLD=$(docker compose config | sed -n 's/^name: //p'); NEW=mcp-tunnel-$(date +%s)
    docker compose -p "$NEW" up -d mcp-proxy && sleep 5 && docker compose -p "$NEW" logs mcp-proxy
    ```

    Continue only if the log shows `mcp-proxy listening`.
  </Step>

  <Step title="Start the new tunnel client">
    When the new tunnel client connects, either project can take a member’s call.

    ```bash
    docker compose -p "${NEW:?}" up -d && sleep 5 && docker compose -p "$NEW" logs tunnel-client
    ```

    Continue only if the log shows `relay authenticated` and no `at capacity` line.
  </Step>

  <Step title="Test the new project">
    Make tool calls from Claude until `docker compose -p "${NEW:?}" logs mcp-proxy` shows `request completed` with status `200` or `202`. Continue only if no call fails.
  </Step>

  <Step title="Stop the first project">
    This command also removes the project and records the new project’s name in `.env`.

    ```bash
    docker compose -p "${OLD:?}" stop tunnel-client && docker compose -p "${OLD:?}" down &&
      sed -i."${NEW:?}" '/^COMPOSE_PROJECT_NAME=/d' .env && rm ".env.$NEW" &&
      printf '\nCOMPOSE_PROJECT_NAME=%s\n' "$NEW" >> .env && unset OLD NEW
    ```

    `docker compose ps` then lists the new project’s containers.
  </Step>
</Steps>

## Reference

<CardGroup cols={2}>
  <Card title="Configuration" icon="settings" href="https://platform.claude.com/docs/en/agents-and-tools/mcp-tunnels/claude-enterprise/configuration">
    Proxy settings and chart values.
  </Card>

  <Card title="Limits and credentials" icon="list" href="https://platform.claude.com/docs/en/agents-and-tools/mcp-tunnels/claude-enterprise/limits">
    Credential lifetimes and maximums.
  </Card>

  <Card title="Releases" icon="list" href="https://platform.claude.com/docs/en/agents-and-tools/mcp-tunnels/claude-enterprise/releases">
    Versions and digests.
  </Card>

  <Card title="Troubleshooting" icon="tool" href="https://platform.claude.com/docs/en/agents-and-tools/mcp-tunnels/claude-enterprise/troubleshooting">
    Match a symptom or an error to its fix.
  </Card>
</CardGroup>