---
title: Check an MCP tunnel in Claude Enterprise
url: https://platform.claude.com/docs/en/agents-and-tools/mcp-tunnels/claude-enterprise/check-a-tunnel
description: Check a tunnel's connection, test it with a tool call, find where a request failed, and print its CA fingerprint.
---

A few commands on each install of the [tunnel stack](https://platform.claude.com/docs/en/agents-and-tools/mcp-tunnels/claude-enterprise/overview#how-it-works) show whether a failure comes from the connection, the certificate, or your MCP server.

For a research preview tunnel in claude.ai (its page shows a **Beta** badge or **Beta token**, or has no **Connect tokens** section), these instructions apply only on release 3.0.0 or later. On an earlier release, follow [Upgrading from research preview](https://platform.claude.com/docs/en/agents-and-tools/mcp-tunnels/claude-enterprise/migration#upgrading-from-research-preview) or contact your Anthropic account team.

Unless a step says otherwise, these rules apply:

* **Helm:** Commands use `values.yaml` and the name `mcp-tunnel`.
* **Docker Compose:** Commands run in the install’s deployment directory.
* **An install with [another install name](https://platform.claude.com/docs/en/agents-and-tools/mcp-tunnels/claude-enterprise/configuration#use-another-name):** Use that name in place of `mcp-tunnel` in each of its steps and commands, including on linked pages.
* **Argo CD or `kubectl apply` (including Kustomize):** Follow the Helm instructions wherever your tool has none of its own.

## Check the connection

Search the tunnel client’s log for `relay authenticated`, which shows that Anthropic accepted the [connect token](https://platform.claude.com/docs/en/agents-and-tools/mcp-tunnels/claude-enterprise/limits#tunnel-credentials).

<Tabs>
  <Tab title="Helm">
    ```bash
    kubectl -n mcp-tunnel get pods -l app.kubernetes.io/component=gateway
    kubectl -n mcp-tunnel logs -l app.kubernetes.io/component=gateway -c tunnel-client --prefix --tail=-1 |
      grep -E "relay authenticated|at capacity"
    ```

    Each pod shows `2/2` under `READY`, the `relay authenticated` lines list your route names, and no `at capacity` line appears.
  </Tab>

  <Tab title="Docker Compose">
    ```bash
    docker compose logs tunnel-client | grep -E "relay authenticated|at capacity"
    ```

    The `relay authenticated` lines list your route names, and no `at capacity` line appears.
  </Tab>
</Tabs>

If your output differs, find your case:

* **No log lines in the first seconds:** Run the search again.
* **Still no `relay authenticated` line:** Follow [The tunnel client never connects](https://platform.claude.com/docs/en/agents-and-tools/mcp-tunnels/claude-enterprise/troubleshooting#the-tunnel-client-never-connects).
* **An `at capacity` line:** Follow [The tunnel is at capacity](https://platform.claude.com/docs/en/agents-and-tools/mcp-tunnels/claude-enterprise/troubleshooting#the-tunnel-is-at-capacity), unless it’s an older line from a Helm pod that shows `2/2`.
* **A pod that stays below `2/2`:** Follow [A rollout doesn’t finish](https://platform.claude.com/docs/en/agents-and-tools/mcp-tunnels/claude-enterprise/troubleshooting#a-rollout-does-not-finish).
* **A missing route name:** [Add the route](https://platform.claude.com/docs/en/agents-and-tools/mcp-tunnels/claude-enterprise/add-a-server#add-the-route).

The lines don’t prove a current connection or a correct domain and certificate. When a server has a connector, [test the tunnel with a tool call](https://platform.claude.com/docs/en/agents-and-tools/mcp-tunnels/claude-enterprise/check-a-tunnel#test-the-tunnel-with-a-tool-call).

## Test the tunnel with a tool call

Test the tunnel with a member of your organization. The member finds the connector in their connector settings in claude.ai and clicks **Connect** to sign in, as [Add a connector by URL](https://claude.com/docs/connectors/custom/add-unlisted#add-a-connector-by-url) describes. Then, the member asks Claude to use one of the connector’s tools.

Within 2 minutes of the call, run the following command.

<Tabs>
  <Tab title="Helm">
    ```bash
    kubectl -n mcp-tunnel logs -l app.kubernetes.io/component=gateway \
      -c mcp-proxy --prefix --tail=-1 --since=2m | grep "request completed"
    ```
  </Tab>

  <Tab title="Docker Compose">
    ```bash
    docker compose logs --since 2m mcp-proxy | grep "request completed"
    ```
  </Tab>
</Tabs>

Find the line with the connector’s hostname in `request_host`. Your MCP server’s response is in `status`:

* **`200` or `202` at the time of the request:** The tunnel works.
* **`401` before sign-in:** This is normal.
* **No line or another status for the call:** [Find where the request failed](https://platform.claude.com/docs/en/agents-and-tools/mcp-tunnels/claude-enterprise/check-a-tunnel#find-where-a-request-failed).

With several clusters or hosts, read the log on each, and repeat the call until each one shows a new line, unless your procedure names the install to test.

## Find where a request failed

Read the last 15 minutes of the tunnel client’s and the proxy’s logs.

<Tabs>
  <Tab title="Helm">
    ```bash
    kubectl -n mcp-tunnel logs -l app.kubernetes.io/component=gateway -c tunnel-client --prefix --tail=-1 --since=15m
    kubectl -n mcp-tunnel logs -l app.kubernetes.io/component=gateway -c mcp-proxy --prefix --tail=-1 --since=15m
    ```
  </Tab>

  <Tab title="Docker Compose">
    ```bash
    docker compose logs --since 15m tunnel-client
    docker compose logs --since 15m mcp-proxy
    ```
  </Tab>
</Tabs>

To find where the request failed, check each point of failure in order:

<Steps>
  <Step title="Check the tunnel client’s connection to Anthropic">
    * **Helm:** [Check that each pod is Ready](https://platform.claude.com/docs/en/agents-and-tools/mcp-tunnels/claude-enterprise/check-a-tunnel#check-the-connection), which takes at least one connection.
    * **Docker Compose:** Run the `doctor` command in [The tunnel client never connects](https://platform.claude.com/docs/en/agents-and-tools/mcp-tunnels/claude-enterprise/troubleshooting#the-tunnel-client-never-connects), and follow the case for its result, even a pass.
  </Step>

  <Step title="Check the TLS handshake between Anthropic and the proxy">
    When it fails, the proxy logs [`tls handshake failed`](https://platform.claude.com/docs/en/agents-and-tools/mcp-tunnels/claude-enterprise/troubleshooting#proxy-logs-tls-handshake-failed) or [`refused inner TLS handshake`](https://platform.claude.com/docs/en/agents-and-tools/mcp-tunnels/claude-enterprise/troubleshooting#proxy-logs-refused-inner-tls-handshake).
  </Step>

  <Step title="Check the proxy’s routing to your MCP server">
    The proxy logs either `request completed` with your server’s status or one of the [Proxy errors](https://platform.claude.com/docs/en/agents-and-tools/mcp-tunnels/claude-enterprise/troubleshooting#routes-and-certificates), which cover `421` and redirects. A `404` can mean a wrong path in the connector URL.
  </Step>
</Steps>

If the logs show nothing for the request, do the organization, certificate, and route checks in [Adding the connector fails, or no tools appear](https://platform.claude.com/docs/en/agents-and-tools/mcp-tunnels/claude-enterprise/troubleshooting#connector-fails).

## Print the CA fingerprint

On a release before 3.0.0, ask your Anthropic account team for the fingerprint of the certificate authority (CA), and revoke no certificate until then.

<Warning>
  When a CA is revoked, requests fail immediately on any install that still uses it, until an Owner adds it again or you replace it.
</Warning>

Print the fingerprint for each install before you ask an Owner (Owner or Primary Owner) to revoke a CA. The 64 hexadecimal characters show which CA under **Certificates** on the tunnel’s page belongs to the install. With your own server certificate, use the **Your own server certificate** tab on any deployment.

<Tabs>
  <Tab title="Helm">
    ```bash
    kubectl -n mcp-tunnel get secret mcp-tunnel -o jsonpath='{.data.ca\.crt}' | base64 -d |
      openssl x509 -noout -fingerprint -sha256 | cut -d= -f2 | tr -d : | tr A-F a-f
    ```
  </Tab>

  <Tab title="Docker Compose">
    Run this command in the deployment directory (on the [first host](https://platform.claude.com/docs/en/agents-and-tools/mcp-tunnels/claude-enterprise/several-installs#first-host) if you added hosts).

    ```bash
    sudo cat data/ca.crt | openssl x509 -noout -fingerprint -sha256 | cut -d= -f2 | tr -d : | tr A-F a-f
    ```
  </Tab>

  <Tab title="Your own server certificate">
    Use the `ca.crt` of the CA that signed this install’s deployed `tls.crt`, which might not be your newest CA.

    From the directory that holds `ca.crt`, print its SHA-256 fingerprint.

    ```bash
    openssl x509 -in ca.crt -noout -fingerprint -sha256 | cut -d= -f2 | tr -d : | tr A-F a-f
    ```
  </Tab>
</Tabs>

## Reference

<CardGroup cols={2}>
  <Card title="Configuration" icon="settings" href="https://platform.claude.com/docs/en/agents-and-tools/mcp-tunnels/claude-enterprise/configuration">
    Proxy settings and chart values.
  </Card>

  <Card title="Setup repairs" icon="tool" href="https://platform.claude.com/docs/en/agents-and-tools/mcp-tunnels/claude-enterprise/repairs">
    Run setup again or revoke an unused CA.
  </Card>
</CardGroup>