---
title: MCP tunnels on several clusters or hosts in Claude Enterprise
url: https://platform.claude.com/docs/en/agents-and-tools/mcp-tunnels/claude-enterprise/several-installs
description: Serve one tunnel from more than one cluster or host, and add or remove an install.
---

One tunnel can run on several clusters or hosts, each with its own install of the [tunnel stack](https://platform.claude.com/docs/en/agents-and-tools/mcp-tunnels/claude-enterprise/overview#how-it-works).

## When to use several clusters or hosts

Use several clusters or hosts when you:

* Want the tunnel to keep serving when one cluster or host stops
* Need to move the tunnel by adding an install and then removing the old one

If you already have a research preview tunnel in claude.ai, first read [Upgrading from research preview](https://platform.claude.com/docs/en/agents-and-tools/mcp-tunnels/claude-enterprise/migration#upgrading-from-research-preview). The page for such a tunnel shows a **Beta** badge or **Beta token**, or has no **Connect tokens** section.

## How several installs work

With two installs, a request can arrive at either one, because any connected tunnel client can receive it. Each install needs the same routes, and each MCP server must accept a request for a session that started through another install.

On Docker Compose, the first host is the one that you set up first. It ran the setup component, unless you use your own server certificate. An added host uses the first host’s server certificate and certificate authority (CA).

## Add a cluster

Read the [best practices for several installs](https://platform.claude.com/docs/en/agents-and-tools/mcp-tunnels/claude-enterprise/several-installs#best-practices), then deploy the Helm chart:

<Steps>
  <Step title="Meet the prerequisites">
    Meet the [Helm prerequisites](https://platform.claude.com/docs/en/agents-and-tools/mcp-tunnels/claude-enterprise/setup#prerequisites), including the new cluster’s IP allowlist entry and outbound connections.
  </Step>

  <Step title="Choose the replica counts">
    Choose `gateway.replicaCount` (2 by default) for each cluster so that all installs total at most three tunnel clients, one for each pod or host. [Apply the change](https://platform.claude.com/docs/en/agents-and-tools/mcp-tunnels/claude-enterprise/apply-a-change#apply-a-change) in each existing cluster whose count changes.
  </Step>

  <Step title="Follow the Helm setup">
    From a new directory, follow the [Helm setup](https://platform.claude.com/docs/en/agents-and-tools/mcp-tunnels/claude-enterprise/setup) from start to end with the count from step 2. The page marks each step that differs for another install of an existing tunnel.
  </Step>
</Steps>

## Add a host

An added Docker Compose host runs one tunnel client. Run three at most across all installs, as the [tunnel limits](https://platform.claude.com/docs/en/agents-and-tools/mcp-tunnels/claude-enterprise/limits#tunnel-limits) explain. Meet the [Docker Compose prerequisites](https://platform.claude.com/docs/en/agents-and-tools/mcp-tunnels/claude-enterprise/setup-docker-compose#prerequisites), including the host’s IP allowlist entry and outbound connections.

Then, to add the host, do these steps on it, and don’t run setup or schedule renewal there:

<Steps>
  <Step title="Prepare the deployment directory">
    Take the `.env` values from the first host’s file.

    <Warning>
      If the host already runs a tunnel stack from a directory named `mcp-tunnel`, use another [install name](https://platform.claude.com/docs/en/agents-and-tools/mcp-tunnels/claude-enterprise/configuration#use-another-name). The same name replaces that stack’s containers and can overwrite its files.
    </Warning>

    Create the directory and its `.env` file with your tunnel ID, tunnel domain, and image digests.

    ```bash
    mkdir -p mcp-tunnel/config && cd mcp-tunnel
    cat > .env <<'EOF'
    TUNNEL_ID=tnl_01...
    TUNNEL_DOMAIN=abc123.tunnel.anthropic.com
    PROXY_IMAGE=us-docker.pkg.dev/anthropic-public-registry/images/tunnel-gateway@<gateway-digest>
    TUNNEL_CLIENT_IMAGE=us-docker.pkg.dev/anthropic-public-registry/images/tunnel-client@<client-digest>
    EOF
    sudo install -d -m 0700 -o 65532 -g 65532 data
    ```
  </Step>

  <Step title="Copy the first host’s files">
    Copy `docker-compose.yaml`, `config/`, `data/tls.crt`, and `data/tls.key` from the first host.
  </Step>

  <Step title="Protect the TLS files">
    Give both TLS files owner `65532` and mode `0600`. Delete any transfer copy.
  </Step>

  <Step title="Store a connect token">
    Ask an Owner (Owner or Primary Owner) for a connect token named for this host.

    From the deployment directory, store the connect token in `data/connect-token`.

    ```bash
    (
      sudo -v && printf 'Connect token: ' && read -rs TOKEN; echo
      [ -n "$TOKEN" ] && printf %s "$TOKEN" |
        sudo install -m 0400 -o 65532 -g 65532 /dev/stdin data/connect-token &&
        sudo ls -l data/connect-token
    )
    ```

    The listing shows the current time and a size above zero.
  </Step>

  <Step title="Start the stack">
    Run `docker compose up -d` and [check the connection](https://platform.claude.com/docs/en/agents-and-tools/mcp-tunnels/claude-enterprise/check-a-tunnel#check-the-connection).

    [Test the tunnel with a tool call](https://platform.claude.com/docs/en/agents-and-tools/mcp-tunnels/claude-enterprise/check-a-tunnel#test-the-tunnel-with-a-tool-call) until the `mcp-proxy` log of this host shows `request completed` with status `200` or `202`.
  </Step>
</Steps>

From now on, [copy each new certificate](https://platform.claude.com/docs/en/agents-and-tools/mcp-tunnels/claude-enterprise/several-installs#copy-a-new-certificate) to this host.

## Copy a new certificate to added hosts

When setup issues the server certificate, only the first host renews it (about every 60 days). Requests fail when a copy expires, so alert on each host’s [certificate expiry date](https://platform.claude.com/docs/en/agents-and-tools/mcp-tunnels/claude-enterprise/maintain#renew-the-server-certificate). After each renewal or new CA, update one added host at a time:

<Steps>
  <Step title="Copy the TLS files">
    Copy `data/tls.crt` and `data/tls.key` from the first host.
  </Step>

  <Step title="Protect the TLS files">
    Give both TLS files owner `65532` and mode `0600`. Delete any transfer copy.
  </Step>

  <Step title="Load the new files">
    [Create both containers again](https://platform.claude.com/docs/en/agents-and-tools/mcp-tunnels/claude-enterprise/apply-a-change#apply-a-change), because a running proxy doesn’t see a file that `mv` or `install` replaced.
  </Step>
</Steps>

If you issue the certificate, [renew your server certificate](https://platform.claude.com/docs/en/agents-and-tools/mcp-tunnels/claude-enterprise/manage-your-certificates#renew-your-server-certificate) on each host.

## Remove one cluster or host

For the last install, [remove the tunnel](https://platform.claude.com/docs/en/agents-and-tools/mcp-tunnels/claude-enterprise/remove-a-tunnel) instead. Otherwise, follow these steps to remove one install, and leave the tunnel and its connectors in place.

Unless a step says otherwise, these rules apply:

* **Helm:** Commands use `values.yaml` and the name `mcp-tunnel`.
* **Docker Compose:** Commands run in the install’s deployment directory.
* **An install with [another install name](https://platform.claude.com/docs/en/agents-and-tools/mcp-tunnels/claude-enterprise/configuration#use-another-name):** Use that name in place of `mcp-tunnel` in each of its steps and commands, including on linked pages.
* **Argo CD or `kubectl apply` (including Kustomize):** Follow the Helm instructions wherever your tool has none of its own.

<Steps>
  <Step title="Find out which installs share the CA">
    [Print the CA fingerprint](https://platform.claude.com/docs/en/agents-and-tools/mcp-tunnels/claude-enterprise/check-a-tunnel#print-the-ca-fingerprint) of each install of the tunnel, including stopped ones and any that share a cluster or host. Use each install’s own name and cluster context on Helm or its own deployment directory on Docker Compose. An added host uses its first host’s CA.

    Record each install’s fingerprint. Two cases differ:

    * **An added host:** Record each fingerprint of the first host whose certificate it uses.
    * **An install partway through a CA replacement:** Use the old CA’s fingerprint from your records and any new one that the command prints.

    Also record a CA that is still served after a return to the old CA or by an install that prints nothing. **Add an old CA that is still served** in [Revoke an unused certificate](https://platform.claude.com/docs/en/agents-and-tools/mcp-tunnels/claude-enterprise/repairs#revoke-an-unused-certificate) describes both cases.
  </Step>

  <Step title="Move the CA if added hosts stay">
    Skip this step unless you’re removing a first host and keeping added hosts that use its certificate.

    To make an added host the first host, copy everything in `data/` except `connect-token` to it from the first host, with the same owner and mode. Delete any transfer copy, but keep your [backup of `data/`](https://platform.claude.com/docs/en/agents-and-tools/mcp-tunnels/claude-enterprise/setup-docker-compose#protect-the-data-directory).

    Then, move the [daily renewal](https://platform.claude.com/docs/en/agents-and-tools/mcp-tunnels/claude-enterprise/setup-docker-compose#schedule-certificate-renewal) to that host. Finally, [create both containers again](https://platform.claude.com/docs/en/agents-and-tools/mcp-tunnels/claude-enterprise/apply-a-change#apply-a-change) there.
  </Step>

  <Step title="Test a remaining install">
    Skip this test only if calls already fail on every install. Repeat the test until the `mcp-proxy` log of a remaining install shows `request completed` with status `200` or `202`. Run the command with that install’s own cluster context, name, and directory.

    Test the tunnel with a member of your organization. The member finds the connector in their connector settings in claude.ai and clicks **Connect** to sign in, as [Add a connector by URL](https://claude.com/docs/connectors/custom/add-unlisted#add-a-connector-by-url) describes. Then, the member asks Claude to use one of the connector’s tools.

    Within 2 minutes of the call, run the following command.

    <Tabs>
      <Tab title="Helm">
        ```bash
        kubectl -n mcp-tunnel logs -l app.kubernetes.io/component=gateway \
          -c mcp-proxy --prefix --tail=-1 --since=2m | grep "request completed"
        ```
      </Tab>

      <Tab title="Docker Compose">
        ```bash
        docker compose logs --since 2m mcp-proxy | grep "request completed"
        ```
      </Tab>
    </Tabs>

    Find the line with the connector’s hostname in `request_host`. Your MCP server’s response is in `status`:

    * **`200` or `202` at the time of the request:** The tunnel works.
    * **`401` before sign-in:** This is normal.
    * **No line or another status for the call:** [Find where the request failed](https://platform.claude.com/docs/en/agents-and-tools/mcp-tunnels/claude-enterprise/check-a-tunnel#find-where-a-request-failed).

    With several clusters or hosts, read the log on each, and repeat the call until each one shows a new line, unless your procedure names the install to test.
  </Step>

  <Step title="Stop the departing install">
    Use the install’s own cluster context, name, and directory.

    <Tabs>
      <Tab title="Helm">
        On Argo CD, turn off automated sync first. On Argo CD or `kubectl apply`, leave out `helm uninstall` and the `&&` before it.

        ```bash
        kubectl -n mcp-tunnel scale deployment/mcp-tunnel --replicas=0
        kubectl -n mcp-tunnel wait --for=delete pod --timeout=330s \
          -l app.kubernetes.io/instance=mcp-tunnel,app.kubernetes.io/component=gateway &&
          helm uninstall mcp-tunnel -n mcp-tunnel
        ```

        If the wait times out, check `kubectl -n mcp-tunnel get pods` for a stuck pod before you run the commands again.

        Without `helm uninstall`, finish the removal when the pods are gone:

        * **Argo CD:** Delete this install’s Application.
        * **`kubectl apply`:** Delete the resources in this install’s manifests from the cluster.
      </Tab>

      <Tab title="Docker Compose">
        Stop the tunnel client and remove the containers.

        ```bash
        docker compose stop tunnel-client && docker compose down
        ```

        Remove any [daily renewal](https://platform.claude.com/docs/en/agents-and-tools/mcp-tunnels/claude-enterprise/setup-docker-compose#schedule-certificate-renewal) of this install from the host’s schedule.

        If `docker compose ls -a` shows other projects from this directory, repeat the stop command for each with `-p <name>` after both uses of `docker compose`.
      </Tab>
    </Tabs>
  </Step>

  <Step title="Revoke its tokens">
    If another install shares the connect token, keep that token until you replace it after the last step.

    Ask an Owner to find these tokens by name on the tunnel’s page and revoke them: this install’s own connect token and any setup token that it got.
  </Step>

  <Step title="Revoke its CA if nothing else uses it">
    <Warning>
      When a CA is revoked, requests fail immediately on any install that still uses it, until an Owner adds it again or you replace it.
    </Warning>

    Leave each CA whose fingerprint you recorded for a remaining install or added host. Also leave any new CA that one of them still has to move to. Give the Owner this install’s other fingerprints to match and revoke under **Certificates**.
  </Step>

  <Step title="Delete its credentials">
    Work on the departing install only. If you moved the CA, check that it’s on the new first host before you delete `data/`.

    Delete the credentials so that a new install doesn’t use the CA again. Use the install’s own cluster context, name, and directory.

    <Tabs>
      <Tab title="Helm">
        With `kubectl -n mcp-tunnel get secrets`, find the `mcp-tunnel` Secret and each one that you created for a token, a CA, or a certificate.

        | Secret | What it holds |
        | ----- | ----- |
        | `mcp-tunnel` | CA and server certificate, stored by setup |
        | `tunnel-connect` | Connect token |
        | `tunnel-setup` | Setup token |
        | `tunnel-ca` | Your own CA |
        | `tunnel-tls` | Your own server certificate |

        Change the `delete secret` command to name each one that you found. A name changes when you replace a connect token or your own CA.

        ```bash
        kubectl -n mcp-tunnel delete secret mcp-tunnel tunnel-connect
        kubectl -n mcp-tunnel get pods,secrets
        ```

        Check that the list shows nothing from this install, apart from any renewal pods that stay on Argo CD. If a failed setup Job or its pods remain, remove the Job and its objects.

        ```bash
        kubectl delete job,sa,role,rolebinding,netpol -n mcp-tunnel \
          --field-selector metadata.name=mcp-tunnel-setup
        ```

        With Argo CD, if an object stays, remove its `argocd.argoproj.io/hook-finalizer` finalizer, for example with `kubectl edit`.
      </Tab>

      <Tab title="Docker Compose">
        Delete `data/` by its full path to protect other directories with that name.

        ```bash
        sudo rm -r /path/to/mcp-tunnel/data
        ```
      </Tab>
    </Tabs>

    When no install uses the CA, delete any backup of these credentials.
  </Step>
</Steps>

If another install shares the connect token, finish by [replacing the connect token](https://platform.claude.com/docs/en/agents-and-tools/mcp-tunnels/claude-enterprise/replace-a-connect-token) there.

## Best practices

* **Connect tokens:** Give each install its own, so that revoking one keeps the others connected.
* **CAs:** Each install with a setup token adds a CA, and a tunnel holds at most two. To keep room for a CA replacement, share [your own CA](https://platform.claude.com/docs/en/agents-and-tools/mcp-tunnels/claude-enterprise/certificates#choose-who-creates-the-certificates) between clusters.

## Reference

<CardGroup cols={2}>
  <Card title="Configuration" icon="settings" href="https://platform.claude.com/docs/en/agents-and-tools/mcp-tunnels/claude-enterprise/configuration">
    Proxy settings and chart values.
  </Card>

  <Card title="Limits and credentials" icon="list" href="https://platform.claude.com/docs/en/agents-and-tools/mcp-tunnels/claude-enterprise/limits">
    Credential lifetimes and maximums.
  </Card>
</CardGroup>