---
title: Add, check, and renew your own MCP tunnel certificates in Claude Enterprise
url: https://platform.claude.com/docs/en/agents-and-tools/mcp-tunnels/claude-enterprise/manage-your-certificates
description: Add a CA to an MCP tunnel, check and renew a server certificate, or change the certificate option.
---

These tasks are for [your own certificates](https://platform.claude.com/docs/en/agents-and-tools/mcp-tunnels/claude-enterprise/certificates). No job renews a server certificate that you issued, and requests fail when it expires.

When the setup component issues the server certificate, [check that renewal runs](https://platform.claude.com/docs/en/agents-and-tools/mcp-tunnels/claude-enterprise/maintain#renew-the-server-certificate) instead.

## Add a CA to the tunnel

Add your certificate authority (CA) before you deploy a certificate from it, because requests fail unless that CA is active on the tunnel.

You need OpenSSL 3, an Owner, and `ca.crt` from a CA that is dedicated to the tunnel and meets the [CA certificate requirements](https://platform.claude.com/docs/en/agents-and-tools/mcp-tunnels/claude-enterprise/certificate-requirements#ca-certificate-requirements). To add the CA, follow these steps:

<Steps>
  <Step title="Print the fingerprint">
    From the directory that holds `ca.crt`, print its SHA-256 fingerprint.

    ```bash
    openssl x509 -in ca.crt -noout -fingerprint -sha256 | cut -d= -f2 | tr -d : | tr A-F a-f
    ```
  </Step>

  <Step title="Have an Owner add the certificate">
    Send `ca.crt` to an Owner, and keep the CA key secret. An Owner (Owner or Primary Owner) opens the tunnel’s page from [**Organization settings > Tunnels**](https://claude.ai/admin-settings/tunnels) in claude.ai. There, the Owner adds the file with **Add certificate**.
  </Step>

  <Step title="Compare the fingerprints">
    Have the Owner copy the full fingerprint from the row just added. Revoking a CA in use makes requests fail, so if the fingerprints differ, the Owner revokes only that row and adds the file again.
  </Step>

  <Step title="Wait before you deploy">
    Wait 1 minute, because a new CA can take time to apply. Then, continue your task.
  </Step>
</Steps>

## Check a server certificate

Check each server certificate that you issue before you deploy it. The proxy can’t detect one that the tunnel doesn’t trust, so the tunnel stack looks healthy while [each request fails](https://platform.claude.com/docs/en/agents-and-tools/mcp-tunnels/claude-enterprise/troubleshooting#proxy-logs-tls-handshake-failed).

<Steps>
  <Step title="Confirm that the CA is active">
    Skip this step only if you added the CA earlier in the same task, because the next step compares only local files.

    From the directory that holds `ca.crt`, print its SHA-256 fingerprint.

    ```bash
    openssl x509 -in ca.crt -noout -fingerprint -sha256 | cut -d= -f2 | tr -d : | tr A-F a-f
    ```

    Have an Owner find the fingerprint under **Certificates** on the tunnel’s page. If that CA isn’t active, find your case:

    * **Never added:** [Add the CA](https://platform.claude.com/docs/en/agents-and-tools/mcp-tunnels/claude-enterprise/manage-your-certificates#add-a-ca-to-the-tunnel).
    * **Revoked or expired:** [Replace the CA](https://platform.claude.com/docs/en/agents-and-tools/mcp-tunnels/claude-enterprise/replace-the-ca).
  </Step>

  <Step title="Check the certificate and its key">
    With OpenSSL 3, run these commands where you keep `ca.crt`, `tls.crt`, and `tls.key`. Replace `docs.abc123.tunnel.anthropic.com` with one of your routes’ hostnames.

    ```bash
    openssl verify -CAfile ca.crt -no-CApath -no-CAstore -x509_strict -purpose sslserver \
      -auth_level 2 -verify_hostname docs.abc123.tunnel.anthropic.com tls.crt
    openssl x509 -in tls.crt -noout -ext subjectAltName
    [ "$(openssl x509 -in tls.crt -noout -pubkey)" = "$(openssl pkey -in tls.key -pubout)" ] && echo "key matches"
    ```

    The certificate passes only when you see all three results:

    * **Trust:** The first command prints `tls.crt: OK`.
    * **Hostnames:** The second shows each route’s hostname or the wildcard for your tunnel domain as a `DNS:` entry.
    * **Key:** The third prints `key matches` with no passphrase prompt.
  </Step>
</Steps>

If a result is missing, compare both certificates with the [certificate requirements](https://platform.claude.com/docs/en/agents-and-tools/mcp-tunnels/claude-enterprise/certificate-requirements), and issue a server certificate that passes.

## Renew your server certificate

Renew your own server certificate before its [expiry date](https://platform.claude.com/docs/en/agents-and-tools/mcp-tunnels/claude-enterprise/maintain#track-expiry-dates) or to add a hostname. The proxy loads the new one with no restart.

Unless a step says otherwise, these rules apply:

* **Helm:** Commands use `values.yaml` and the name `mcp-tunnel`.
* **Docker Compose:** Commands run in the install’s deployment directory.
* **An install with [another install name](https://platform.claude.com/docs/en/agents-and-tools/mcp-tunnels/claude-enterprise/configuration#use-another-name):** Use that name in place of `mcp-tunnel` in each of its steps and commands, including on linked pages.
* **Argo CD or `kubectl apply` (including Kustomize):** Follow the Helm instructions wherever your tool has none of its own.

To renew the certificate, follow these steps:

<Steps>
  <Step title="Issue the new certificate">
    From your CA, issue a new `tls.crt` and `tls.key` that meet the [server certificate requirements](https://platform.claude.com/docs/en/agents-and-tools/mcp-tunnels/claude-enterprise/certificate-requirements#server-certificate-requirements).
  </Step>

  <Step title="Check the new certificate">
    [Check the server certificate](https://platform.claude.com/docs/en/agents-and-tools/mcp-tunnels/claude-enterprise/manage-your-certificates#check-a-server-certificate), and continue only if it passes.
  </Step>

  <Step title="Write both files to each install">
    <Tabs>
      <Tab title="Helm">
        From the directory that holds the new files, update the `tunnel-tls` Secret that `serverCertSecret` names.

        ```bash
        kubectl -n mcp-tunnel create secret generic tunnel-tls \
          --from-file=tls.crt --from-file=tls.key --dry-run=client -o yaml |
          kubectl -n mcp-tunnel patch secret tunnel-tls --patch-file /dev/stdin
        ```
      </Tab>

      <Tab title="Docker Compose">
        From the deployment directory, copy the new files over the old ones. Replace `/path/to` with the directory that holds them. Use `cp`, because the proxy doesn’t see a file that `mv` or `install` replaced.

        ```bash
        sudo cp /path/to/tls.key data/tls.key && sudo cp /path/to/tls.crt data/tls.crt
        ```
      </Tab>
    </Tabs>
  </Step>

  <Step title="Check that the proxy loaded the certificate">
    If the pods are in `Init` on Helm, delete them so that they restart, and skip this check.

    On each install, [read the `mcp-proxy` log](https://platform.claude.com/docs/en/agents-and-tools/mcp-tunnels/claude-enterprise/check-a-tunnel#find-where-a-request-failed). It shows `TLS certificate reloaded` within 2 minutes of writing the files.
  </Step>
</Steps>

If that line is missing, find what the log shows:

* **`reload cert failed` with no reload after it:** The proxy still serves the old certificate, so correct the files.
* **No failure, and you used `mv` or `install` on Docker Compose:** [Create both containers again](https://platform.claude.com/docs/en/agents-and-tools/mcp-tunnels/claude-enterprise/apply-a-change#apply-a-change). They start with the new files.
* **No failure otherwise:** The proxy didn’t see the files, so check that you wrote them to this install.

## Change the certificate option

Replace the running install with a second one that uses the new [certificate option](https://platform.claude.com/docs/en/agents-and-tools/mcp-tunnels/claude-enterprise/certificates#choose-who-creates-the-certificates). Both count toward the [tunnel limits](https://platform.claude.com/docs/en/agents-and-tools/mcp-tunnels/claude-enterprise/limits#tunnel-limits), and either can receive any request while both are connected. Finish any [CA replacement](https://platform.claude.com/docs/en/agents-and-tools/mcp-tunnels/claude-enterprise/replace-the-ca) before you start.

### Add the second install

To add an install with the new option, follow these steps:

<Steps>
  <Step title="Stay within three tunnel clients">
    With two [added hosts](https://platform.claude.com/docs/en/agents-and-tools/mcp-tunnels/claude-enterprise/several-installs#first-host), [remove one added host](https://platform.claude.com/docs/en/agents-and-tools/mcp-tunnels/claude-enterprise/several-installs#remove-one-cluster-or-host) first.

    On Helm, choose the second install’s `gateway.replicaCount` so that all installs total at most three tunnel clients (pods and hosts), or one can be refused. Beside one default install, which has two, use `1`. If three already run, lower one install’s count and [apply the change](https://platform.claude.com/docs/en/agents-and-tools/mcp-tunnels/claude-enterprise/apply-a-change#apply-a-change) first.
  </Step>

  <Step title="Choose a name and a directory">
    Choose [another install name](https://platform.claude.com/docs/en/agents-and-tools/mcp-tunnels/claude-enterprise/configuration#use-another-name) for the second install, and use it in each step and command for that install. Work in a new directory, so that the first install’s files aren’t overwritten.
  </Step>

  <Step title="Check whether to remove the first install early">
    Skip this step unless all of these are true:

    * The second install needs a CA that isn’t on the tunnel yet.
    * Another install uses the tunnel’s second CA.
    * No other install, except added hosts, shares the first install’s CA.

    To remove the first install early, first [remove any added hosts](https://platform.claude.com/docs/en/agents-and-tools/mcp-tunnels/claude-enterprise/several-installs#remove-one-cluster-or-host) of the first install. Then, [remove the first install](https://platform.claude.com/docs/en/agents-and-tools/mcp-tunnels/claude-enterprise/several-installs#remove-one-cluster-or-host), using its own name and directory. There, an Owner revokes its CA if nothing else uses it.
  </Step>

  <Step title="Set up the second install">
    Set up the second install with the new option and any count from step 1. Follow the [Helm setup](https://platform.claude.com/docs/en/agents-and-tools/mcp-tunnels/claude-enterprise/setup) or [Docker Compose setup](https://platform.claude.com/docs/en/agents-and-tools/mcp-tunnels/claude-enterprise/setup-docker-compose) from start to end as another install of an existing tunnel.
  </Step>
</Steps>

### Remove the first install

Continue only when the second install passes the setup page’s tool call test. To move any added hosts and remove the first install, follow these steps:

<Steps>
  <Step title="Move any added hosts">
    If you [added Docker Compose hosts](https://platform.claude.com/docs/en/agents-and-tools/mcp-tunnels/claude-enterprise/several-installs#first-host), they still use the first install’s CA. With each host’s own name and directory, [remove the host](https://platform.claude.com/docs/en/agents-and-tools/mcp-tunnels/claude-enterprise/several-installs#remove-one-cluster-or-host) and [add the host again](https://platform.claude.com/docs/en/agents-and-tools/mcp-tunnels/claude-enterprise/several-installs#add-a-host) from the second install, the new first host.
  </Step>

  <Step title="Remove the first install if you haven’t yet">
    Unless you removed it early, [remove the first install](https://platform.claude.com/docs/en/agents-and-tools/mcp-tunnels/claude-enterprise/several-installs#remove-one-cluster-or-host), using its own name and directory. There, an Owner revokes its CA if nothing else uses it.
  </Step>

  <Step title="Add back any hosts that you removed">
    If the second install has passed its test, [add any host](https://platform.claude.com/docs/en/agents-and-tools/mcp-tunnels/claude-enterprise/several-installs#add-a-host) that you removed in step 1 or 3 of [Add the second install](https://platform.claude.com/docs/en/agents-and-tools/mcp-tunnels/claude-enterprise/manage-your-certificates#add-the-second-install), and use the second install as its first host.
  </Step>

  <Step title="Optional: Raise the replica count on Helm">
    On Helm, you can raise the second install’s `gateway.replicaCount` to the first install’s value and [apply the change](https://platform.claude.com/docs/en/agents-and-tools/mcp-tunnels/claude-enterprise/apply-a-change#apply-a-change).
  </Step>
</Steps>

## Reference

<CardGroup cols={2}>
  <Card title="Certificate requirements" icon="lock" href="https://platform.claude.com/docs/en/agents-and-tools/mcp-tunnels/claude-enterprise/certificate-requirements">
    Rules for your CA and server certificate.
  </Card>

  <Card title="Limits and credentials" icon="list" href="https://platform.claude.com/docs/en/agents-and-tools/mcp-tunnels/claude-enterprise/limits">
    Credential lifetimes and maximums.
  </Card>
</CardGroup>