---
title: MCP tunnel expiry and renewal in Claude Enterprise
url: https://platform.claude.com/docs/en/agents-and-tools/mcp-tunnels/claude-enterprise/maintain
description: Track when a tunnel's tokens and certificates expire, and check that the server certificate renews.
---

Requests through the tunnel fail when the [tunnel stack](https://platform.claude.com/docs/en/agents-and-tools/mcp-tunnels/claude-enterprise/overview#how-it-works)’s connect token, server certificate, or certificate authority (CA) expires.

If a credential leaked, [respond to the leak](https://platform.claude.com/docs/en/agents-and-tools/mcp-tunnels/claude-enterprise/respond-to-a-leak) before anything else, even on a research preview tunnel.

If you already have a research preview tunnel in claude.ai, first read [Upgrading from research preview](https://platform.claude.com/docs/en/agents-and-tools/mcp-tunnels/claude-enterprise/migration#upgrading-from-research-preview). The page for such a tunnel shows a **Beta** badge or **Beta token**, or has no **Connect tokens** section.

## Track expiry dates

Set a reminder for each of these [tunnel credentials](https://platform.claude.com/docs/en/agents-and-tools/mcp-tunnels/claude-enterprise/limits#tunnel-credentials). Your rows depend on your [certificate option](https://platform.claude.com/docs/en/agents-and-tools/mcp-tunnels/claude-enterprise/certificates#choose-who-creates-the-certificates).

An Owner (Owner or Primary Owner) opens the tunnel’s page from [**Organization settings > Tunnels**](https://claude.ai/admin-settings/tunnels) in claude.ai. **Revoke** is in each token’s and CA’s three-dot menu. A tunnel can hold more than one connect token and CA, so deploy a new credential before an Owner revokes the old one.

| Credential | Option | Expiry date | What to do before then |
| ----- | ----- | ----- | ----- |
| Connect token | All | On the tunnel’s page | [Replace the connect token](https://platform.claude.com/docs/en/agents-and-tools/mcp-tunnels/claude-enterprise/replace-a-connect-token) |
| Server certificate | Setup token or your own CA | In your install | [Check that renewal runs](https://platform.claude.com/docs/en/agents-and-tools/mcp-tunnels/claude-enterprise/maintain#renew-the-server-certificate) |
| CA | Setup token | On the tunnel’s page | [Replace the CA that setup created](https://platform.claude.com/docs/en/agents-and-tools/mcp-tunnels/claude-enterprise/replace-the-ca#replace-the-ca-that-setup-created) |
| CA | Your own CA | On the tunnel’s page | [Replace your own CA](https://platform.claude.com/docs/en/agents-and-tools/mcp-tunnels/claude-enterprise/replace-the-ca#replace-your-own-ca) more than 90 days early |
| Server certificate | Your own server certificate | Set by you | [Renew your server certificate](https://platform.claude.com/docs/en/agents-and-tools/mcp-tunnels/claude-enterprise/manage-your-certificates#renew-your-server-certificate) |
| CA | Your own server certificate | Set by you | [Replace the CA of your server certificate](https://platform.claude.com/docs/en/agents-and-tools/mcp-tunnels/claude-enterprise/replace-the-ca#replace-the-ca-of-your-server-certificate) |

The tunnel’s page warns 30 days before the last valid connect token or CA expires, but the warning has gaps:

* It never covers the server certificate.
* It’s silent while another install’s token or CA lasts longer.
* It’s too late for the **Your own CA** option, as [Replace your own CA](https://platform.claude.com/docs/en/agents-and-tools/mcp-tunnels/claude-enterprise/replace-the-ca#replace-your-own-ca) explains.

## Check that the server certificate renews

Check each [install of the stack](https://platform.claude.com/docs/en/agents-and-tools/mcp-tunnels/claude-enterprise/overview#how-it-works). When 30 days or less remain, the daily renewal signs a new certificate with the install’s CA. It needs no token or API call, and that install’s proxy needs no restart.

With your own server certificate, which every `kubectl apply` install uses, skip this section and [renew your server certificate](https://platform.claude.com/docs/en/agents-and-tools/mcp-tunnels/claude-enterprise/manage-your-certificates#renew-your-server-certificate) yourself.

Unless a step says otherwise, these rules apply:

* **Helm:** Commands use `values.yaml` and the name `mcp-tunnel`.
* **Docker Compose:** Commands run in the install’s deployment directory.
* **An install with [another install name](https://platform.claude.com/docs/en/agents-and-tools/mcp-tunnels/claude-enterprise/configuration#use-another-name):** Use that name in place of `mcp-tunnel` in each of its steps and commands, including on linked pages.
* **Argo CD or `kubectl apply` (including Kustomize):** Follow the Helm instructions wherever your tool has none of its own.

<Tabs>
  <Tab title="Helm">
    The `mcp-tunnel-cert-renew` CronJob runs the renewal, so alert on its failed Jobs. Read the expiry date:

    ```bash
    kubectl -n mcp-tunnel get secret mcp-tunnel -o jsonpath='{.data.tls\.crt}' | base64 -d |
      openssl x509 -noout -enddate
    ```
  </Tab>

  <Tab title="Docker Compose">
    Only the first host renews. It uses the [daily schedule](https://platform.claude.com/docs/en/agents-and-tools/mcp-tunnels/claude-enterprise/setup-docker-compose#schedule-certificate-renewal) from setup. [Copy each new certificate](https://platform.claude.com/docs/en/agents-and-tools/mcp-tunnels/claude-enterprise/several-installs#copy-a-new-certificate) to any added hosts. Read the expiry date on each host:

    ```bash
    sudo openssl x509 -in data/tls.crt -noout -enddate
    ```
  </Tab>
</Tabs>

While renewal works, the date stays about 30 days away or more. If it’s closer or has passed, see [The server certificate expired or didn’t renew](https://platform.claude.com/docs/en/agents-and-tools/mcp-tunnels/claude-enterprise/troubleshooting#the-server-certificate-expired). A later date doesn’t prove that it works, so check again when that date is under 30 days away.

Renewal doesn’t check the CA’s expiry date, so also check it on the tunnel’s page.

## Considerations

* **Changes:** To deploy a new route or setting, [apply a change](https://platform.claude.com/docs/en/agents-and-tools/mcp-tunnels/claude-enterprise/apply-a-change). If you must run at the tunnel client limit on Helm, change the [rollout strategy](https://platform.claude.com/docs/en/agents-and-tools/mcp-tunnels/claude-enterprise/configuration#rollout-strategy).
* **Removal:** [Remove a tunnel](https://platform.claude.com/docs/en/agents-and-tools/mcp-tunnels/claude-enterprise/remove-a-tunnel) that you retire.

## Reference

<CardGroup cols={2}>
  <Card title="Configuration" icon="settings" href="https://platform.claude.com/docs/en/agents-and-tools/mcp-tunnels/claude-enterprise/configuration">
    Proxy settings and chart values.
  </Card>

  <Card title="Limits and credentials" icon="list" href="https://platform.claude.com/docs/en/agents-and-tools/mcp-tunnels/claude-enterprise/limits">
    Credential lifetimes and maximums.
  </Card>
</CardGroup>