---
title: Replace an MCP tunnel CA in Claude Enterprise
url: https://platform.claude.com/docs/en/agents-and-tools/mcp-tunnels/claude-enterprise/replace-the-ca
description: Move a running tunnel to a new certificate authority, whether setup created the CA or you supplied it.
---

Requests fail when your MCP tunnel’s certificate authority (CA) expires, and the [tunnel stack](https://platform.claude.com/docs/en/agents-and-tools/mcp-tunnels/claude-enterprise/overview#how-it-works) doesn’t renew it. Finish the replacement before the CA’s [expiry date](https://platform.claude.com/docs/en/agents-and-tools/mcp-tunnels/claude-enterprise/maintain#track-expiry-dates) or, if you supplied a CA and its key, more than 90 days before. If a credential leaked, first check [when to respond to a leak](https://platform.claude.com/docs/en/agents-and-tools/mcp-tunnels/claude-enterprise/respond-to-a-leak#choose-a-response).

If you already have a research preview tunnel in claude.ai, first read [Upgrading from research preview](https://platform.claude.com/docs/en/agents-and-tools/mcp-tunnels/claude-enterprise/migration#upgrading-from-research-preview). The page for such a tunnel shows a **Beta** badge or **Beta token**, or has no **Connect tokens** section.

## Choose your procedure

Find what you supplied when you deployed. Every `kubectl apply` or Kustomize install uses the last row and the Helm steps. For a revoked CA, first read [If the CA was revoked](https://platform.claude.com/docs/en/agents-and-tools/mcp-tunnels/claude-enterprise/replace-the-ca#if-the-ca-was-revoked).

| You supplied | Helm values | Docker Compose `setup` service | Procedure |
| ----- | ----- | ----- | ----- |
| No certificate | No `caSecret` or `serverCertSecret` | `--register-ca` | [Replace the CA that setup created](https://platform.claude.com/docs/en/agents-and-tools/mcp-tunnels/claude-enterprise/replace-the-ca#replace-the-ca-that-setup-created) |
| A CA and its key | `caSecret` | `--ca-dir` | [Replace your own CA](https://platform.claude.com/docs/en/agents-and-tools/mcp-tunnels/claude-enterprise/replace-the-ca#replace-your-own-ca) |
| A server certificate | `serverCertSecret` | None | [Replace the CA of your server certificate](https://platform.claude.com/docs/en/agents-and-tools/mcp-tunnels/claude-enterprise/replace-the-ca#replace-the-ca-of-your-server-certificate) |

### If the CA was revoked

Follow the [procedure for what you supplied](https://platform.claude.com/docs/en/agents-and-tools/mcp-tunnels/claude-enterprise/replace-the-ca#choose-your-procedure), with these changes:

* If a connect token leaked, first deploy the new token, as [Respond to a leaked token](https://platform.claude.com/docs/en/agents-and-tools/mcp-tunnels/claude-enterprise/respond-to-a-leak#respond-to-a-leaked-token) describes.
* Skip revoking the old CA.
* If the procedure uses a setup token, still have an Owner revoke it and, on Helm, delete the `tunnel-setup` Secret.

## Prepare for the replacement

Each procedure needs the following:

* A terminal with OpenSSL 3 and access to each install
* For `helm upgrade`, the chart version and digest from your records or a [recovered digest](https://platform.claude.com/docs/en/agents-and-tools/mcp-tunnels/claude-enterprise/configuration#helm-upgrade-options)
* An Owner
* Room for one more CA under the tunnel’s [limit of two CAs](https://platform.claude.com/docs/en/agents-and-tools/mcp-tunnels/claude-enterprise/limits#tunnel-limits)

An Owner (Owner or Primary Owner) opens the tunnel’s page from [**Organization settings > Tunnels**](https://claude.ai/admin-settings/tunnels) in claude.ai. If **Certificates** lists two that aren’t revoked, including expired ones, use the first case that matches:

| Case | What to do |
| ----- | ----- |
| A replacement is partway done, and setup didn’t stop at the limit of two certificates | Continue it with the old fingerprint from your records, and make no room. |
| Two clusters or [first hosts](https://platform.claude.com/docs/en/agents-and-tools/mcp-tunnels/claude-enterprise/several-installs#first-host) each use one of them | [Remove one install](https://platform.claude.com/docs/en/agents-and-tools/mcp-tunnels/claude-enterprise/replace-the-ca#remove-one-install-to-make-room). |
| Any other case | [Revoke an unused certificate](https://platform.claude.com/docs/en/agents-and-tools/mcp-tunnels/claude-enterprise/repairs#revoke-an-unused-certificate). |

If setup stopped at the limit during a replacement, don’t start that procedure again. After you make room, continue at **Run setup** with the old fingerprint from your records.

Unless a step says otherwise, these rules apply:

* **Helm:** Commands use `values.yaml` and the name `mcp-tunnel`.
* **Docker Compose:** Commands run in the install’s deployment directory.
* **An install with [another install name](https://platform.claude.com/docs/en/agents-and-tools/mcp-tunnels/claude-enterprise/configuration#use-another-name):** Use that name in place of `mcp-tunnel` in each of its steps and commands, including on linked pages.
* **Argo CD or `kubectl apply` (including Kustomize):** Follow the Helm instructions wherever your tool has none of its own.

### Remove one install to make room

[Remove the install](https://platform.claude.com/docs/en/agents-and-tools/mcp-tunnels/claude-enterprise/several-installs#remove-one-cluster-or-host) whose CA expired or expires first, after you remove any hosts that you added to it. Then, find your case:

* **The other CA needs no replacement:** Add the install again, and stop there.
* **Otherwise:** Add it only after the procedure’s last step, because a new CA takes the room that the procedure needs.

To add it, [add the cluster](https://platform.claude.com/docs/en/agents-and-tools/mcp-tunnels/claude-enterprise/several-installs#add-a-cluster) or [add each host](https://platform.claude.com/docs/en/agents-and-tools/mcp-tunnels/claude-enterprise/several-installs#add-a-host), and don’t reuse a revoked CA. For hosts with no first host left, first get new tokens and [set up a Docker Compose host](https://platform.claude.com/docs/en/agents-and-tools/mcp-tunnels/claude-enterprise/setup-docker-compose) with the same tunnel and routes, skipping **Create a tunnel and its tokens**.

## Replace the CA that setup created

Use these steps only if you supplied no certificate. If your Helm values set `caSecret` or `serverCertSecret`, [choose another procedure](https://platform.claude.com/docs/en/agents-and-tools/mcp-tunnels/claude-enterprise/replace-the-ca#choose-your-procedure).

The setup component keeps a stored CA when it runs again, so you delete that CA and then run setup. First, [prepare for the replacement](https://platform.claude.com/docs/en/agents-and-tools/mcp-tunnels/claude-enterprise/replace-the-ca#prepare-for-the-replacement), and don’t delete the CA until the tunnel has room for a new one. Then, check these conditions, and correct any value that differs:

<Tabs>
  <Tab title="Helm">
    Check these values in `values.yaml` or, on Argo CD, in the Application:

    * `tunnel.domain` is set.
    * `certificates` has only `setupTokenSecret`, which names the `tunnel-setup` Secret.
    * `setup.skip` isn’t `true`.
  </Tab>

  <Tab title="Docker Compose">
    The `setup` service and `.env` match the [reference deployment](https://platform.claude.com/docs/en/agents-and-tools/mcp-tunnels/claude-enterprise/setup-docker-compose#write-docker-compose-yaml), apart from your own values, any forward proxy lines, and any `COMPOSE_PROJECT_NAME` line.
  </Tab>
</Tabs>

To replace the CA, work in the cluster or on the [first host](https://platform.claude.com/docs/en/agents-and-tools/mcp-tunnels/claude-enterprise/several-installs#first-host), and use your install’s name if it isn’t `mcp-tunnel`:

<Steps>
  <Step title="Record the old fingerprint">
    [Print the CA fingerprint](https://platform.claude.com/docs/en/agents-and-tools/mcp-tunnels/claude-enterprise/check-a-tunnel#print-the-ca-fingerprint) and record it.
  </Step>

  <Step title="Get a setup token">
    Ask an Owner to create a [setup token](https://platform.claude.com/docs/en/agents-and-tools/mcp-tunnels/claude-enterprise/limits#tunnel-credentials) for this tunnel under **Setup tokens**.

    <Tabs>
      <Tab title="Helm">
        Create the setup token’s Secret, and paste the token at the prompt.

        ```bash
        kubectl -n mcp-tunnel delete secret tunnel-setup --ignore-not-found
        (
          printf 'Setup token: '; read -rs TOKEN; echo
          [ -n "$TOKEN" ] && printf %s "$TOKEN" |
            kubectl -n mcp-tunnel create secret generic tunnel-setup \
              --from-file=setup-token=/dev/stdin
        )
        ```

        `kubectl` prints `secret/tunnel-setup created`.
      </Tab>

      <Tab title="Docker Compose">
        Keep the token ready to paste.
      </Tab>
    </Tabs>
  </Step>

  <Step title="Delete the stored CA">
    <Warning>
      You can’t undo deleting the stored CA, and nothing can renew the server certificate until setup passes.
    </Warning>

    Delete the CA, then run setup immediately.

    <Tabs>
      <Tab title="Helm">
        ```bash
        kubectl -n mcp-tunnel patch secret mcp-tunnel \
          -p '{"data":{"ca.crt":null,"ca.key":null,"ca-pending.crt":null,"ca-pending.key":null}}'
        ```
      </Tab>

      <Tab title="Docker Compose">
        ```bash
        sudo rm data/ca.crt data/ca.key
        ```
      </Tab>
    </Tabs>
  </Step>

  <Step title="Run setup">
    <Tabs>
      <Tab title="Helm">
        Upgrade at your recorded chart version and digest with no further edit. With Argo CD, start a manual sync instead.

        ```bash
        helm upgrade mcp-tunnel \
          oci://us-docker.pkg.dev/anthropic-public-registry/charts/tunnel:<chart-version>@<chart-digest> \
          -n mcp-tunnel \
          -f values.yaml &&
          kubectl -n mcp-tunnel rollout status deployment/mcp-tunnel &&
          kubectl -n mcp-tunnel get pods -l app.kubernetes.io/component=gateway
        ```
      </Tab>

      <Tab title="Docker Compose">
        From the deployment directory, run the setup component, which writes its CA and the proxy’s server certificate to `data/` and keeps a CA that it finds there. Paste the setup token at the prompt.

        ```bash
        (
          printf 'Setup token: '; read -rs API_TOKEN; echo
          export API_TOKEN
          docker compose run --rm -T -e API_TOKEN setup </dev/null
        )
        ```

        The log ends with `init completed successfully`.
      </Tab>
    </Tabs>

    If setup fails, [correct the setup error](https://platform.claude.com/docs/en/agents-and-tools/mcp-tunnels/claude-enterprise/troubleshooting#setup-errors) and run it again before you continue. If you continue without doing so, the failure stays hidden: the proxy serves its current certificate until that expires. The daily renewal doesn’t report the problem until 30 days before that date.
  </Step>

  <Step title="Serve the new certificate">
    Check that the stored CA signed the stored server certificate. Continue only if the check prints `OK`. Otherwise, revoke nothing.

    <Tabs>
      <Tab title="Helm">
        The first command overwrites any `ca.crt` in the current directory.

        ```bash
        kubectl -n mcp-tunnel get secret mcp-tunnel -o jsonpath='{.data.ca\.crt}' | base64 -d > ca.crt
        kubectl -n mcp-tunnel get secret mcp-tunnel -o jsonpath='{.data.tls\.crt}' | base64 -d |
          openssl verify -no-CApath -no-CAstore -CAfile ca.crt &&
          kubectl -n mcp-tunnel rollout restart deployment/mcp-tunnel &&
          kubectl -n mcp-tunnel rollout status deployment/mcp-tunnel
        ```
      </Tab>

      <Tab title="Docker Compose">
        Run the check.

        ```bash
        sudo openssl verify -no-CApath -no-CAstore -CAfile data/ca.crt data/tls.crt
        ```

        From the deployment directory, rerun `docker compose logs --since 1h mcp-proxy` until it shows `TLS certificate reloaded` with a time after setup ran. If that line is missing after 2 minutes, [create the proxy and tunnel client containers again](https://platform.claude.com/docs/en/agents-and-tools/mcp-tunnels/claude-enterprise/apply-a-change#apply-a-change) instead.

        If you added hosts, [copy the new certificate to each one](https://platform.claude.com/docs/en/agents-and-tools/mcp-tunnels/claude-enterprise/several-installs#copy-a-new-certificate).
      </Tab>
    </Tabs>
  </Step>

  <Step title="Check the new CA">
    Print the CA fingerprint again, and compare it with the old one. If it hasn’t changed, revoke nothing, check this procedure’s conditions, and start again at **Delete the stored CA**.

    Otherwise, wait until no old pod is left (Helm) and each added host has the new server certificate (Docker Compose). Then, [test the tunnel with a tool call](https://platform.claude.com/docs/en/agents-and-tools/mcp-tunnels/claude-enterprise/check-a-tunnel#test-the-tunnel-with-a-tool-call).
  </Step>

  <Step title="Revoke the old CA and the setup token">
    <Warning>
      When a CA is revoked, requests fail immediately on any install that still uses it, until an Owner adds it again or you replace it.
    </Warning>

    When the test passes, ask an Owner to revoke the CA with the old fingerprint under **Certificates**.

    Keep the setup token until the test passes, too. Have an Owner revoke each setup token that you got for this replacement (under **Setup tokens**), unless it’s already revoked. On Helm, delete any `tunnel-setup` Secret.
  </Step>
</Steps>

## Replace your own CA

Use these steps only if you supplied a CA and its key, because they put the CA key in the deployment. The setup component issues each server certificate for 90 days and refuses a CA that expires sooner.

First, [prepare for the replacement](https://platform.claude.com/docs/en/agents-and-tools/mcp-tunnels/claude-enterprise/replace-the-ca#prepare-for-the-replacement). Then, follow these steps to replace your CA:

<Steps>
  <Step title="Record the old CA’s fingerprint">
    [Print the CA fingerprint](https://platform.claude.com/docs/en/agents-and-tools/mcp-tunnels/claude-enterprise/check-a-tunnel#print-the-ca-fingerprint) and record it.
  </Step>

  <Step title="Create the new CA">
    <Warning>
      Keep your company CA out of the deployment. Anyone who can read the namespace’s Secrets (Kubernetes) or `data/` (Docker Compose) can read the CA key.
    </Warning>

    In a new, empty directory, create a CA for this tunnel only.

    ```bash
    (umask 077; openssl req -x509 -newkey ec -pkeyopt ec_paramgen_curve:secp384r1 \
      -pkeyopt ec_param_enc:named_curve -nodes -sha384 -days 1825 -keyout ca.key -out ca.crt \
      -config <(printf '%s\n' '[req]' prompt=no distinguished_name=dn x509_extensions=ca \
        '[dn]' 'CN=MCP Tunnel CA' '[ca]' basicConstraints=critical,CA:TRUE,pathlen:0 \
        keyUsage=critical,keyCertSign,cRLSign subjectKeyIdentifier=hash))
    ```
  </Step>

  <Step title="Add the new CA to the tunnel">
    With an Owner, [add the CA to the tunnel](https://platform.claude.com/docs/en/agents-and-tools/mcp-tunnels/claude-enterprise/manage-your-certificates#add-a-ca-to-the-tunnel).
  </Step>

  <Step title="Issue a server certificate from the new CA">
    <Tabs>
      <Tab title="Helm">
        <Warning>
          This step puts the new certificate in service, and `helm rollback` doesn’t undo that.
        </Warning>

        To issue the certificate, work in each cluster, and use your install’s name if it isn’t `mcp-tunnel`. Use a new Secret name in place of `tunnel-ca`.

        From the directory that holds the `ca.crt` and `ca.key` to deploy, create the CA’s Secret.

        ```bash
        kubectl -n mcp-tunnel create secret generic tunnel-ca \
          --from-file=ca.crt --from-file=ca.key
        ```

        Record the old Secret’s name from `certificates.caSecret`, then set that value to the new name.

        To run setup, upgrade with `setup.force=true` at your recorded chart version and digest. With Argo CD, instead run one full sync with `setup.skip: false`, then set it back to `true`.

        ```bash
        helm upgrade mcp-tunnel \
          oci://us-docker.pkg.dev/anthropic-public-registry/charts/tunnel:<chart-version>@<chart-digest> \
          -n mcp-tunnel \
          -f values.yaml \
          --set setup.force=true
        ```
      </Tab>

      <Tab title="Docker Compose">
        The command overwrites the old CA’s files in `data/own-ca/` before it runs setup. Only before you run it the first time, put the old `ca.crt` (`sudo cat data/own-ca/ca.crt`) in your secrets manager with the old `ca.key`. Keep both until the old CA is revoked, because going back needs them.

        Run the command from the deployment directory (on the [first host](https://platform.claude.com/docs/en/agents-and-tools/mcp-tunnels/claude-enterprise/several-installs#first-host) if you added hosts). Replace `/path/to` with the directory that holds the new CA.

        ```bash
        sudo install -m 0400 -o 65532 -g 65532 /path/to/ca.crt /path/to/ca.key data/own-ca/ &&
          docker compose run --rm -T setup
        ```
      </Tab>
    </Tabs>
  </Step>

  <Step title="Check the certificate, then restart or reload the proxy">
    From the directory that holds the new `ca.crt`, check that the new CA signed the stored certificate. If the check doesn’t print `OK`, revoke nothing. Instead, [correct any setup error](https://platform.claude.com/docs/en/agents-and-tools/mcp-tunnels/claude-enterprise/troubleshooting#setup-errors) and repeat the previous step, but don’t overwrite the old Secret name in your records.

    <Tabs>
      <Tab title="Helm">
        In each cluster, run these commands.

        ```bash
        kubectl -n mcp-tunnel get secret mcp-tunnel -o jsonpath='{.data.tls\.crt}' | base64 -d |
          openssl verify -no-CApath -no-CAstore -CAfile ca.crt &&
          kubectl -n mcp-tunnel rollout restart deployment/mcp-tunnel &&
          kubectl -n mcp-tunnel rollout status deployment/mcp-tunnel
        ```

        Wait until the rollout ends and `kubectl -n mcp-tunnel get pods -l app.kubernetes.io/component=gateway` shows no old pod.

        To go back while the old CA is active and has more than 90 days left, set `certificates.caSecret` to the old name and run setup as in the previous step. Then, repeat this step with the old `ca.crt` before anyone revokes the new CA, and don’t revoke the old one. Finally, [revoke an unused certificate](https://platform.claude.com/docs/en/agents-and-tools/mcp-tunnels/claude-enterprise/repairs#revoke-an-unused-certificate) and delete the new Secret.
      </Tab>

      <Tab title="Docker Compose">
        On the same host, run the check. Replace `/path/to/mcp-tunnel` with the deployment directory.

        ```bash
        sudo cat /path/to/mcp-tunnel/data/tls.crt | openssl verify -no-CApath -no-CAstore -CAfile ca.crt
        ```

        From the deployment directory, rerun `docker compose logs --since 1h mcp-proxy` until it shows `TLS certificate reloaded` with a time after setup ran. If that line is missing after 2 minutes, [create the proxy and tunnel client containers again](https://platform.claude.com/docs/en/agents-and-tools/mcp-tunnels/claude-enterprise/apply-a-change#apply-a-change) instead.

        If you added hosts, [copy the new certificate to each one](https://platform.claude.com/docs/en/agents-and-tools/mcp-tunnels/claude-enterprise/several-installs#copy-a-new-certificate).

        To go back while the old CA is active and has more than 90 days left, repeat the previous step and this step with the old CA’s files, including the copy to each added host. Finish before anyone revokes the new CA, and don’t revoke the old one. Finally, [revoke an unused certificate](https://platform.claude.com/docs/en/agents-and-tools/mcp-tunnels/claude-enterprise/repairs#revoke-an-unused-certificate).
      </Tab>
    </Tabs>
  </Step>

  <Step title="Secure the new CA key">
    Move the new CA’s `ca.key` from the directory where you created it to your secrets manager.
  </Step>

  <Step title="Test the tunnel">
    When each install serves the new certificate, [test the tunnel with a tool call](https://platform.claude.com/docs/en/agents-and-tools/mcp-tunnels/claude-enterprise/check-a-tunnel#test-the-tunnel-with-a-tool-call).
  </Step>

  <Step title="Revoke the old CA">
    <Warning>
      When a CA is revoked, requests fail immediately on any install that still uses it, until an Owner adds it again or you replace it.
    </Warning>

    When the test passes, ask an Owner to revoke the CA with the old fingerprint under **Certificates**.
  </Step>

  <Step title="Delete the old CA’s Secret on Helm">
    In each cluster, delete the Secret whose name you recorded and any unused new Secret from a repeated step. Keep the `mcp-tunnel` Secret and the one that `certificates.caSecret` names.
  </Step>
</Steps>

## Replace the CA of your server certificate

If you supplied a server certificate, first [prepare for the replacement](https://platform.claude.com/docs/en/agents-and-tools/mcp-tunnels/claude-enterprise/replace-the-ca#prepare-for-the-replacement). Then, follow these steps to replace its CA:

<Steps>
  <Step title="Record the old CA’s fingerprint">
    Use the `ca.crt` of the CA that signed the deployed `tls.crt`, and record the result.

    From the directory that holds `ca.crt`, print its SHA-256 fingerprint.

    ```bash
    openssl x509 -in ca.crt -noout -fingerprint -sha256 | cut -d= -f2 | tr -d : | tr A-F a-f
    ```
  </Step>

  <Step title="Create the new CA">
    Dedicate the new CA to the tunnel, and keep its certificate in a new directory.

    In your certificate system, create a self-signed root CA that meets all the [CA certificate requirements](https://platform.claude.com/docs/en/agents-and-tools/mcp-tunnels/claude-enterprise/certificate-requirements#ca-certificate-requirements). Save its certificate as `ca.crt`.
  </Step>

  <Step title="Add the new CA to the tunnel">
    With an Owner, [add the CA to the tunnel](https://platform.claude.com/docs/en/agents-and-tools/mcp-tunnels/claude-enterprise/manage-your-certificates#add-a-ca-to-the-tunnel).
  </Step>

  <Step title="Deploy a certificate from the new CA">
    [Renew your server certificate](https://platform.claude.com/docs/en/agents-and-tools/mcp-tunnels/claude-enterprise/manage-your-certificates#renew-your-server-certificate) from the new CA on every install, and use the new `ca.crt` to check it.
  </Step>

  <Step title="Stop serving the old certificate">
    <Tabs>
      <Tab title="Helm">
        In each cluster, run `kubectl -n mcp-tunnel rollout restart deployment/mcp-tunnel`.

        Wait until the rollout ends and `kubectl -n mcp-tunnel get pods -l app.kubernetes.io/component=gateway` shows no old pod.
      </Tab>

      <Tab title="Docker Compose">
        Continue only when each host meets one condition:

        * `docker compose logs --since 1h mcp-proxy` shows `TLS certificate reloaded` with a time after you copied the new files.
        * You created its containers again after that copy.
      </Tab>
    </Tabs>
  </Step>

  <Step title="Test the tunnel">
    When each install serves the new certificate, [test the tunnel with a tool call](https://platform.claude.com/docs/en/agents-and-tools/mcp-tunnels/claude-enterprise/check-a-tunnel#test-the-tunnel-with-a-tool-call).
  </Step>

  <Step title="Revoke the old CA">
    <Warning>
      When a CA is revoked, requests fail immediately on any install that still uses it, until an Owner adds it again or you replace it.
    </Warning>

    When the test passes, ask an Owner to revoke the CA with the old fingerprint under **Certificates**.
  </Step>
</Steps>

## Reference

<CardGroup cols={2}>
  <Card title="Configuration" icon="settings" href="https://platform.claude.com/docs/en/agents-and-tools/mcp-tunnels/claude-enterprise/configuration">
    Proxy settings and chart values.
  </Card>

  <Card title="Setup repairs" icon="tool" href="https://platform.claude.com/docs/en/agents-and-tools/mcp-tunnels/claude-enterprise/repairs">
    Run setup again or revoke an unused CA.
  </Card>
</CardGroup>