---
title: Respond to a compromised MCP tunnel in Claude Enterprise
url: https://platform.claude.com/docs/en/agents-and-tools/mcp-tunnels/claude-enterprise/respond-to-a-compromise
description: Archive and replace a compromised tunnel, or check each tunnel after an Owner account compromise.
---

An intruder with the connect token and a certificate’s private key from your [tunnel stack](https://platform.claude.com/docs/en/agents-and-tools/mcp-tunnels/claude-enterprise/overview#how-it-works) can run a proxy that Anthropic trusts and read your requests.

The response to a compromise shuts the tunnel down and replaces it.

## When to respond to a compromise

Respond to a compromise when you:

* Could have exposed both a [connect token and a setup token](https://platform.claude.com/docs/en/agents-and-tools/mcp-tunnels/claude-enterprise/limits#tunnel-credentials)
* Could have exposed the private key of your certificate authority (CA) or server certificate, or the `mcp-tunnel` Secret or `data/` directory that can hold it
* Suspect an intruder in a cluster or host that runs the stack, or in an Owner’s account or session
* Checked each install’s CA fingerprint, and nobody can account for a CA or token on the tunnel
* Failed twice to revoke a leaked token

If you suspect an intruder in a cluster or host, respond for each tunnel that has an install there.

If the tunnel’s page shows a **Beta** badge or a **Beta token**, or has no **Connect tokens** section, first [respond for a research preview tunnel](https://platform.claude.com/docs/en/agents-and-tools/mcp-tunnels/claude-enterprise/respond-to-a-leak#if-you-have-a-research-preview-tunnel). Skip this if those steps sent you here. If none of the cases applies, [respond to a leaked token](https://platform.claude.com/docs/en/agents-and-tools/mcp-tunnels/claude-enterprise/respond-to-a-leak#respond-to-a-leaked-token) instead.

Otherwise, two people start the response together:

* **An Owner (Owner or Primary Owner)** starts at [Archive the tunnel](https://platform.claude.com/docs/en/agents-and-tools/mcp-tunnels/claude-enterprise/respond-to-a-compromise#archive-the-tunnel) and does the steps that name the Owner.
* **The engineer who runs the stack** starts at [Save the logs](https://platform.claude.com/docs/en/agents-and-tools/mcp-tunnels/claude-enterprise/respond-to-a-compromise#save-the-logs), does the others, and runs the commands in each cluster and host. After **Save the logs**, continue only for an archived tunnel, apart from the check of each tunnel.

If your organization doesn’t have [access to MCP tunnels](https://platform.claude.com/docs/en/agents-and-tools/mcp-tunnels/claude-enterprise/overview#get-access), the tunnel’s page shows a **Tunnel token** instead of a banner or **Beta token**. Choose your steps by what you can do with that token:

* **You can show its value:** Follow the steps for “This is a beta tunnel.”
* **You can only rotate it:** Follow the steps for a **Beta token**.

## Archive the tunnel (Owner)

<Warning>
  Archiving is permanent, and you add your connectors again afterward with new URLs.
</Warning>

If only an Owner’s account could be compromised, [check each tunnel](https://platform.claude.com/docs/en/agents-and-tools/mcp-tunnels/claude-enterprise/respond-to-a-compromise#if-an-owners-account-could-be-compromised) first, and archive only one with an unknown certificate or token. If no tunnel has one, stop here and tell the engineer. Do the later steps only for an archived tunnel.

Unless the tunnel is already archived, go to [**Organization settings > Tunnels**](https://claude.ai/admin-settings/tunnels) and select **Archive** in the tunnel’s three-dot menu, which closes its connections. Then, tell the engineer.

If either case applies, [check each tunnel](https://platform.claude.com/docs/en/agents-and-tools/mcp-tunnels/claude-enterprise/respond-to-a-compromise#if-an-owners-account-could-be-compromised) before you continue:

* An Owner’s account could also be compromised. Secure it first.
* A cluster or host could be exposed, and the tunnel’s page showed “Use connect tokens for this tunnel” or a **Beta token**. If you have to check a tunnel on a release before 3.0.0, ask your Anthropic account team for the check, and revoke no certificate until then.

## Revoke the tunnel’s tokens (Owner)

Skip this step for a tunnel whose banner said “This is a beta tunnel.”

Archiving doesn’t revoke the tokens. On the **Tunnels** page, set **Status** to **All** and open the archived tunnel. Revoke each token under **Setup tokens** and **Connect tokens**. If a revoke fails, tell the engineer.

## Save the logs

Save the logs to `~/tunnel-logs.txt`. Use another file name for each further install or project. Spend 1 minute at most.

Unless a step says otherwise, these rules apply:

* **Helm:** Commands use `values.yaml` and the name `mcp-tunnel`.
* **Docker Compose:** Commands run in the install’s deployment directory.
* **An install with [another install name](https://platform.claude.com/docs/en/agents-and-tools/mcp-tunnels/claude-enterprise/configuration#use-another-name):** Use that name in place of `mcp-tunnel` in each of its steps and commands, including on linked pages.
* **Argo CD or `kubectl apply` (including Kustomize):** Follow the Helm instructions wherever your tool has none of its own.

<Tabs>
  <Tab title="Helm">
    ```bash
    for p in false true; do
      (umask 077; kubectl logs -n mcp-tunnel -l app.kubernetes.io/instance=mcp-tunnel --previous=$p \
        --all-containers --prefix --timestamps --tail=-1 --ignore-errors --request-timeout=20s >> ~/tunnel-logs.txt)
    done
    ```
  </Tab>

  <Tab title="Docker Compose">
    ```bash
    (umask 077; docker compose logs --timestamps > ~/tunnel-logs.txt)
    ```

    If `docker compose ls -a` shows other projects from the deployment directory, repeat the command for each with `-p <name>` before `logs`.
  </Tab>
</Tabs>

Copy each file, which can hold sensitive data, to a safe system, but don’t delay the next step.

## Stop the tunnel stack immediately

Run these commands, which cut open calls, as soon as the Owner has archived the tunnel and not before. If you stop first, an attacker’s tunnel client could be the only one connected.

<Tabs>
  <Tab title="Helm">
    With Argo CD, turn off automated sync first. With Argo CD or `kubectl apply`, leave out the `helm uninstall` line.

    ```bash
    kubectl delete deployment,replicaset -n mcp-tunnel -l app.kubernetes.io/instance=mcp-tunnel --cascade=orphan
    kubectl delete pod -n mcp-tunnel --grace-period=1 \
      -l app.kubernetes.io/instance=mcp-tunnel,app.kubernetes.io/component=gateway
    helm uninstall mcp-tunnel -n mcp-tunnel
    kubectl -n mcp-tunnel get pods
    ```

    If the last command lists a tunnel pod, run the commands again. Only these can stay:

    * The `mcp-tunnel-setup` pods of a failed setup Job, until you delete the stored credentials
    * With Argo CD, finished pods of the `mcp-tunnel-cert-renew` CronJob
  </Tab>

  <Tab title="Docker Compose">
    ```bash
    docker compose down -t 0
    ```

    Stop each other project from the deployment directory with `docker compose -p <name> down -t 0`.
  </Tab>
</Tabs>

If you haven’t copied the log files, copy them now.

## Remove the connectors (Owner)

Skip this step if this tunnel’s connectors are already removed. In [**Organization settings > Connectors**](https://claude.ai/admin-settings/connectors), an Owner removes each custom connector that points at the tunnel domain.

## Notify Anthropic and investigate

Report and investigate the incident:

<Steps>
  <Step title="Notify Anthropic">
    Contact your Anthropic account team, and report any revoke that failed.
  </Step>

  <Step title="Rotate OAuth tokens and secrets">
    For each server that the tunnel routes to, including any authorization server, rotate the OAuth tokens and secrets that it issued.
  </Step>

  <Step title="Review the logs">
    Review the saved logs and your MCP servers’ logs for unrecognized activity.
  </Step>
</Steps>

## Delete the stored credentials

To delete the credentials, follow these steps:

<Steps>
  <Step title="Decide what to keep and what to delete">
    If your security team needs evidence, first put one copy in encrypted offline storage, and keep it. Include your own CA, if you deployed one, and each other backup in what you delete.
  </Step>

  <Step title="Handle what can still run">
    If the tunnel’s banner said “This is a beta tunnel,” you don’t reuse its Helm values or Docker Compose directory. Handle what can still run:

    * **Docker Compose:** Remove the [daily renewal](https://platform.claude.com/docs/en/agents-and-tools/mcp-tunnels/claude-enterprise/setup-docker-compose#schedule-certificate-renewal) unless you reuse the directory.
    * **Argo CD:** If you don’t reuse the Application, delete it, because automated sync brings the Deployment back.
    * **`kubectl apply`:** Delete the resources in this install’s manifests from the cluster.
  </Step>

  <Step title="Delete the credentials">
    Delete the credentials so that a new install doesn’t use the CA again. Use the install’s own cluster context, name, and directory.

    <Tabs>
      <Tab title="Helm">
        With `kubectl -n mcp-tunnel get secrets`, find the `mcp-tunnel` Secret and each one that you created for a token, a CA, or a certificate.

        | Secret | What it holds |
        | ----- | ----- |
        | `mcp-tunnel` | CA and server certificate, stored by setup |
        | `tunnel-connect` | Connect token |
        | `tunnel-setup` | Setup token |
        | `tunnel-ca` | Your own CA |
        | `tunnel-tls` | Your own server certificate |

        Change the `delete secret` command to name each one that you found. A name changes when you replace a connect token or your own CA.

        ```bash
        kubectl -n mcp-tunnel delete secret mcp-tunnel tunnel-connect
        kubectl -n mcp-tunnel get pods,secrets
        ```

        Check that the list shows nothing from this install, apart from any renewal pods that stay on Argo CD. If a failed setup Job or its pods remain, remove the Job and its objects.

        ```bash
        kubectl delete job,sa,role,rolebinding,netpol -n mcp-tunnel \
          --field-selector metadata.name=mcp-tunnel-setup
        ```

        With Argo CD, if an object stays, remove its `argocd.argoproj.io/hook-finalizer` finalizer, for example with `kubectl edit`.
      </Tab>

      <Tab title="Docker Compose">
        Delete `data/` by its full path to protect other directories with that name.

        ```bash
        sudo rm -r /path/to/mcp-tunnel/data
        ```
      </Tab>
    </Tabs>

    When no install uses the CA, delete any backup of these credentials.

    Keep any evidence copy.
  </Step>
</Steps>

## Set up a new tunnel

To restore service, the Owner and the engineer follow these steps:

<Steps>
  <Step title="Rebuild what could be compromised">
    If a cluster or host could be compromised, rebuild or replace it.
  </Step>

  <Step title="Choose your files">
    Follow the first case that applies, if any:

    * **The old tunnel’s banner said “This is a beta tunnel”:** Use new files. On Helm, start from a new `values.yaml`, because chart 3 refuses the values and images of the research preview’s chart 2. On Docker Compose, use a new directory, because the old `.env` can hold the old token or key.
    * **You keep your Helm values or `.env`:** Read [Update the files that you reuse](https://platform.claude.com/docs/en/agents-and-tools/mcp-tunnels/claude-enterprise/respond-to-a-compromise#if-you-reuse-your-files).
  </Step>

  <Step title="Set up the new tunnel">
    Follow the [Helm setup](https://platform.claude.com/docs/en/agents-and-tools/mcp-tunnels/claude-enterprise/setup) or [Docker Compose setup](https://platform.claude.com/docs/en/agents-and-tools/mcp-tunnels/claude-enterprise/setup-docker-compose). Use new tokens and a new CA, and add the connectors again.
  </Step>
</Steps>

### Update the files that you reuse

After the Owner creates the new tunnel and before you install, put its ID and domain in your files.

<Tabs>
  <Tab title="Helm">
    Change `tunnel.id` and `tunnel.domain`, and set `tunnel.connectTokenSecret` to the new token’s Secret.

    With Argo CD, make the changes in the Application and keep its name, which is safe to reuse because its stack is stopped. Record your [`setup.skip` value](https://platform.claude.com/docs/en/agents-and-tools/mcp-tunnels/claude-enterprise/configuration#argo-cd), then set `setup.skip: false`. After the first successful sync, restore your earlier value and automated sync.
  </Tab>

  <Tab title="Docker Compose">
    Change `TUNNEL_ID` and `TUNNEL_DOMAIN` in `.env`. Instead of the commands in [Prepare the deployment directory](https://platform.claude.com/docs/en/agents-and-tools/mcp-tunnels/claude-enterprise/setup-docker-compose#prepare-the-deployment-directory), run `sudo install -d -m 0700 -o 65532 -g 65532 data` in your directory.
  </Tab>
</Tabs>

## Check each tunnel

Do this check when a step sends you here. If an Owner’s account could be compromised, secure it first. Then, check each active tunnel.

<Warning>
  When a CA is revoked, requests fail immediately on any install that still uses it, until an Owner adds it again or you replace it.
</Warning>

Never add a CA again if its key could be exposed.

To check the tunnel’s certificates and tokens, the engineer lists the CAs that should be there, and the Owner compares:

<Steps>
  <Step title="List the CAs in use">
    [Print the CA fingerprint](https://platform.claude.com/docs/en/agents-and-tools/mcp-tunnels/claude-enterprise/check-a-tunnel#print-the-ca-fingerprint) of each install of the tunnel, including stopped ones and any that share a cluster or host. Use each install’s own name and cluster context on Helm or its own deployment directory on Docker Compose. An added host uses its first host’s CA.
  </Step>

  <Step title="Add any other CA that a proxy might still serve">
    The Owner helps with this step.

    The proxy can use an old CA that the command doesn’t print. Add the old fingerprint from your records in either case:

    * A CA replacement failed or isn’t finished, or a CA was lost, and a proxy, including one on an added host, might still serve the old server certificate.
    * An install that has ever connected to this tunnel prints either nothing or a fingerprint that an Owner doesn’t find under **Certificates**.

    If you went back to the old CA, and a proxy, including one on an added host, might still serve a certificate from the new one, add the new CA’s fingerprint.
  </Step>

  <Step title="Allow for a CA that you have no record of">
    A CA from the previous step, old or new, accounts for one certificate in the next step only if all of these are true:

    * A case in the previous step applies, including a return to the old CA.
    * A running proxy might still serve that CA.
    * You have no record of its fingerprint.

    If all three are true, the Owner revokes no certificate on the tunnel, contacts your Anthropic account team, and still checks the tokens.
  </Step>

  <Step title="Compare the list with the tunnel’s page (Owner)">
    The engineer gives the list to the Owner, who compares **Certificates** with it and checks each token. Follow the first case that applies, if any:

    * **A certificate or token is unknown:** No cluster or host uses it, and no Owner recognizes it. Revoke it unless the previous step rules that out. In either case, [respond to a compromised MCP tunnel](https://platform.claude.com/docs/en/agents-and-tools/mcp-tunnels/claude-enterprise/respond-to-a-compromise).
    * **Your CA was revoked:** Calls fail until the CA is replaced. If a connect token leaked, first have [new connect tokens](https://platform.claude.com/docs/en/agents-and-tools/mcp-tunnels/claude-enterprise/respond-to-a-leak#deploy-new-connect-tokens) deployed. Then, ask the engineer to follow [If the CA was revoked](https://platform.claude.com/docs/en/agents-and-tools/mcp-tunnels/claude-enterprise/replace-the-ca#if-the-ca-was-revoked).
  </Step>
</Steps>

Then, go back to the step that sent you here. A tunnel that failed the check needs no second check.

## Reference

<CardGroup cols={2}>
  <Card title="Configuration" icon="settings" href="https://platform.claude.com/docs/en/agents-and-tools/mcp-tunnels/claude-enterprise/configuration">
    Proxy settings and chart values.
  </Card>

  <Card title="Security model" icon="shield" href="https://platform.claude.com/docs/en/agents-and-tools/mcp-tunnels/claude-enterprise/security">
    What a tunnel protects and what remains.
  </Card>
</CardGroup>