---
title: MCP tunnel certificate requirements in Claude Enterprise
url: https://platform.claude.com/docs/en/agents-and-tools/mcp-tunnels/claude-enterprise/certificate-requirements
description: The requirements that your own CA and server certificate must meet.
---

These requirements apply to [your own certificates](https://platform.claude.com/docs/en/agents-and-tools/mcp-tunnels/claude-enterprise/certificates). A successful upload doesn’t prove that your certificate authority (CA) meets them all, so also [check any server certificate](https://platform.claude.com/docs/en/agents-and-tools/mcp-tunnels/claude-enterprise/manage-your-certificates#check-a-server-certificate) that you issue from it.

## CA certificate requirements

Rows that name a [certificate option](https://platform.claude.com/docs/en/agents-and-tools/mcp-tunnels/claude-enterprise/certificates#choose-who-creates-the-certificates) apply only to it. For a new CA, use ECDSA P-384.

| Item | Requirement |
| ----- | ----- |
| File | One PEM-encoded certificate of at most 8 kB |
| Type | A private, self-signed root |
| Use | Dedicated to the tunnel |
| Validity | Within its validity period |
| Validity, **Your own CA** | More than 90 days remain (see [Replace your own CA](https://platform.claude.com/docs/en/agents-and-tools/mcp-tunnels/claude-enterprise/replace-the-ca#replace-your-own-ca)) |
| Signature | SHA-256 or stronger |
| Key, **Your own CA** | ECDSA only (no passphrase) |
| Key, **Your own server certificate** | RSA (2,048 bits or larger) or ECDSA |
| ECDSA curve | Named curve P-256, P-384, or P-521 |
| `BasicConstraints` | `CA:TRUE`, marked critical |
| `KeyUsage` | Includes `keyCertSign` |
| `SubjectKeyIdentifier` | Present |

Two kinds of CA don’t meet the type requirement:

* **Intermediate CA:** It uploads without an error, but each request fails when the tunnel has no other CA.
* **Publicly trusted root:** Anthropic refuses it.

## Server certificate requirements

These requirements apply only when you issue the server certificate.

| Item | Requirement |
| ----- | ----- |
| Files | `tls.crt` and `tls.key`, both PEM-encoded |
| Issuer | Signed directly by a CA that is active on the tunnel (added and not revoked or expired) |
| Validity | Within its validity period |
| Signature | SHA-256 or stronger |
| Key | RSA (2,048 bits or larger) or ECDSA on the named curve P-256, P-384, or P-521 |
| Key passphrase | None |
| `AuthorityKeyIdentifier` | Present and matches the CA’s `SubjectKeyIdentifier` |
| Subject Alternative Name | Either a DNS name for each [route’s hostname](https://platform.claude.com/docs/en/agents-and-tools/mcp-tunnels/claude-enterprise/overview#how-it-works) or the wildcard `*.<your-tunnel-domain>`, which covers all routes |
| `ExtendedKeyUsage` | Includes `serverAuth`, if the extension is present |

## More on MCP tunnels

<CardGroup cols={2}>
  <Card title="How MCP tunnels work" icon="link" href="https://platform.claude.com/docs/en/agents-and-tools/mcp-tunnels/claude-enterprise/overview">
    Get access and follow a request’s path.
  </Card>

  <Card title="Set up with Helm" icon="rocket" href="https://platform.claude.com/docs/en/agents-and-tools/mcp-tunnels/claude-enterprise/setup">
    Deploy on Kubernetes and test a tool call.
  </Card>

  <Card title="Set up with Docker Compose" icon="rocket" href="https://platform.claude.com/docs/en/agents-and-tools/mcp-tunnels/claude-enterprise/setup-docker-compose">
    Deploy on a Linux host and test a tool call.
  </Card>

  <Card title="Expiry and renewal" icon="clock" href="https://platform.claude.com/docs/en/agents-and-tools/mcp-tunnels/claude-enterprise/maintain">
    Track when tokens and certificates expire.
  </Card>

  <Card title="Migration" icon="code" href="https://platform.claude.com/docs/en/agents-and-tools/mcp-tunnels/claude-enterprise/migration">
    Upgrade a release or leave research preview.
  </Card>

  <Card title="Troubleshooting" icon="tool" href="https://platform.claude.com/docs/en/agents-and-tools/mcp-tunnels/claude-enterprise/troubleshooting">
    Match a symptom or an error to its fix.
  </Card>
</CardGroup>

## More reference

<CardGroup cols={2}>
  <Card title="Configuration" icon="settings" href="https://platform.claude.com/docs/en/agents-and-tools/mcp-tunnels/claude-enterprise/configuration">
    Proxy settings and chart values.
  </Card>

  <Card title="Network requirements" icon="link" href="https://platform.claude.com/docs/en/agents-and-tools/mcp-tunnels/claude-enterprise/network-requirements">
    Hostnames, ports, and forward proxy settings.
  </Card>

  <Card title="Limits and credentials" icon="list" href="https://platform.claude.com/docs/en/agents-and-tools/mcp-tunnels/claude-enterprise/limits">
    Credential lifetimes and maximums.
  </Card>

  <Card title="Security model" icon="shield" href="https://platform.claude.com/docs/en/agents-and-tools/mcp-tunnels/claude-enterprise/security">
    What a tunnel protects and what remains.
  </Card>

  <Card title="Setup repairs" icon="tool" href="https://platform.claude.com/docs/en/agents-and-tools/mcp-tunnels/claude-enterprise/repairs">
    Run setup again or revoke an unused CA.
  </Card>

  <Card title="Releases" icon="list" href="https://platform.claude.com/docs/en/agents-and-tools/mcp-tunnels/claude-enterprise/releases">
    Versions and digests.
  </Card>
</CardGroup>