---
title: MCP tunnel limits and credentials in Claude Enterprise
url: https://platform.claude.com/docs/en/agents-and-tools/mcp-tunnels/claude-enterprise/limits
description: The credentials that a tunnel uses, its maximums, and the limits that MCP servers must fit.
---

## Tunnel credentials

An Owner (Owner or Primary Owner) creates connect tokens and setup tokens in claude.ai and selects their lifetimes. Each token works for one tunnel. This table assumes that the setup component of the [tunnel stack](https://platform.claude.com/docs/en/agents-and-tools/mcp-tunnels/claude-enterprise/overview#how-it-works) creates the certificates:

| Credential | What it does | Lifetime | Upkeep |
| ----- | ----- | ----- | ----- |
| Connect token | Lets a tunnel client connect to the tunnel and receive its requests | 90, 180, or 365 days | An Owner creates a new one, and you [replace the connect token](https://platform.claude.com/docs/en/agents-and-tools/mcp-tunnels/claude-enterprise/replace-a-connect-token). |
| Server certificate | Identifies your proxy to Anthropic | 90 days | **Helm:** The chart schedules renewal. **Docker Compose:** You [schedule renewal](https://platform.claude.com/docs/en/agents-and-tools/mcp-tunnels/claude-enterprise/setup-docker-compose#schedule-certificate-renewal). |
| Certificate authority (CA) | Signs the server certificate | 5 years | You [replace the CA](https://platform.claude.com/docs/en/agents-and-tools/mcp-tunnels/claude-enterprise/replace-the-ca), with a new setup token from an Owner. |
| Setup token | Lets the setup component add, view, and revoke the tunnel’s CAs | 1 or 7 days | An Owner revokes it after setup. A running install doesn’t need it. |

Requests fail when the connect token, the server certificate, or the CA expires. With [your own certificates](https://platform.claude.com/docs/en/agents-and-tools/mcp-tunnels/claude-enterprise/certificates), you need no setup token, and the upkeep differs. [Track expiry dates](https://platform.claude.com/docs/en/agents-and-tools/mcp-tunnels/claude-enterprise/maintain#track-expiry-dates) covers each case.

### Tunnel certificate API

The setup component adds its CA through Anthropic’s tunnel certificate API, which is in beta. If your code calls the API with a setup token, send the required `anthropic-beta: mcp-tunnels-2026-06-22` header.

## Tunnel maximums

| Limit | Value | What counts | At the limit |
| ----- | ----- | ----- | ----- |
| Tunnels in an organization | 10 | Tunnels that aren’t archived, including each [research preview tunnel in claude.ai](https://platform.claude.com/docs/en/agents-and-tools/mcp-tunnels/claude-enterprise/migration#upgrading-from-research-preview) | claude.ai shows [Limit of 10 tunnels reached](https://platform.claude.com/docs/en/agents-and-tools/mcp-tunnels/claude-enterprise/troubleshooting#limit-of-10-tunnels-reached). |
| Routes on a tunnel | 100 | Every route, including any for an OAuth authorization server | Above 100, the stack’s tunnel client can’t connect, and none of its routes work. |
| Tunnel clients on a tunnel | 4 at a time (run 3 at most) | Each pod or host that runs the tunnel stack | Above 4, a tunnel client can connect at first and be refused at a later reconnection. |
| CAs on a tunnel | 2 | CA certificates that aren’t revoked, including expired ones | claude.ai shows [Limit of 2 certificates reached](https://platform.claude.com/docs/en/agents-and-tools/mcp-tunnels/claude-enterprise/troubleshooting#limit-of-2-certificates-reached), or [setup fails at the limit](https://platform.claude.com/docs/en/agents-and-tools/mcp-tunnels/claude-enterprise/troubleshooting#setup-fails-with-a-maximum-of-2-certificates). |

Run three tunnel clients at most across all clusters and hosts, because a change can add one.

A tunnel’s token maximums are 20 connect tokens and 20 setup tokens. Each counts until it’s revoked, even after it expires.

## Limits for MCP servers

| Limit | Details |
| ----- | ----- |
| IP version | The proxy connects to MCP servers over IPv4 only. |
| Allowed address ranges | The proxy connects only to addresses in an allowed range and logs `IP validation failed` for any other. By default, it allows only the [RFC 1918 private ranges](https://platform.claude.com/docs/en/agents-and-tools/mcp-tunnels/claude-enterprise/configuration#proxy-settings), and you can [allow another address range](https://platform.claude.com/docs/en/agents-and-tools/mcp-tunnels/claude-enterprise/configuration#allowed-ips). |
| Call length | A tool call can run for up to 240 seconds under the [size and timeout limits for connectors](https://claude.com/docs/connectors/building/index#design-within-the-size-and-timeout-limits). |
| Interrupted calls | Any call in progress can fail when the tunnel client’s connections close, which happens routinely at any time of day. The member or Claude has to send a failed call again. A long call has more risk, so make long-running tools safe to call more than once. |
| OAuth sign-in | Each member signs in to the MCP server, because auto-connect with [Enterprise Managed Auth](https://claude.com/docs/connectors/building/enterprise-managed-auth) doesn’t work through a tunnel. |

## More on MCP tunnels

<CardGroup cols={2}>
  <Card title="How MCP tunnels work" icon="link" href="https://platform.claude.com/docs/en/agents-and-tools/mcp-tunnels/claude-enterprise/overview">
    Get access and follow a request’s path.
  </Card>

  <Card title="Set up with Helm" icon="rocket" href="https://platform.claude.com/docs/en/agents-and-tools/mcp-tunnels/claude-enterprise/setup">
    Deploy on Kubernetes and test a tool call.
  </Card>

  <Card title="Set up with Docker Compose" icon="rocket" href="https://platform.claude.com/docs/en/agents-and-tools/mcp-tunnels/claude-enterprise/setup-docker-compose">
    Deploy on a Linux host and test a tool call.
  </Card>

  <Card title="Expiry and renewal" icon="clock" href="https://platform.claude.com/docs/en/agents-and-tools/mcp-tunnels/claude-enterprise/maintain">
    Track when tokens and certificates expire.
  </Card>

  <Card title="Migration" icon="code" href="https://platform.claude.com/docs/en/agents-and-tools/mcp-tunnels/claude-enterprise/migration">
    Upgrade a release or leave research preview.
  </Card>

  <Card title="Troubleshooting" icon="tool" href="https://platform.claude.com/docs/en/agents-and-tools/mcp-tunnels/claude-enterprise/troubleshooting">
    Match a symptom or an error to its fix.
  </Card>
</CardGroup>

## More reference

<CardGroup cols={2}>
  <Card title="Configuration" icon="settings" href="https://platform.claude.com/docs/en/agents-and-tools/mcp-tunnels/claude-enterprise/configuration">
    Proxy settings and chart values.
  </Card>

  <Card title="Network requirements" icon="link" href="https://platform.claude.com/docs/en/agents-and-tools/mcp-tunnels/claude-enterprise/network-requirements">
    Hostnames, ports, and forward proxy settings.
  </Card>

  <Card title="Security model" icon="shield" href="https://platform.claude.com/docs/en/agents-and-tools/mcp-tunnels/claude-enterprise/security">
    What a tunnel protects and what remains.
  </Card>

  <Card title="Setup repairs" icon="tool" href="https://platform.claude.com/docs/en/agents-and-tools/mcp-tunnels/claude-enterprise/repairs">
    Run setup again or revoke an unused CA.
  </Card>

  <Card title="Releases" icon="list" href="https://platform.claude.com/docs/en/agents-and-tools/mcp-tunnels/claude-enterprise/releases">
    Versions and digests.
  </Card>

  <Card title="Wrong domain or ID" icon="tool" href="https://platform.claude.com/docs/en/agents-and-tools/mcp-tunnels/claude-enterprise/correct-a-domain-or-id">
    Correct the value that setup stored.
  </Card>
</CardGroup>