---
title: MCP tunnel network requirements in Claude Enterprise
url: https://platform.claude.com/docs/en/agents-and-tools/mcp-tunnels/claude-enterprise/network-requirements
description: The outbound connections, IP allowlist behavior, and forward proxy settings that the tunnel stack needs.
---

## Outbound connections

The [tunnel stack](https://platform.claude.com/docs/en/agents-and-tools/mcp-tunnels/claude-enterprise/overview#how-it-works) needs DNS, these outbound connections, and no inbound firewall rules.

| Component | Destination | Port and protocol | Used during |
| ----- | ----- | ----- | ----- |
| `tunnel-client`, the tunnel client | `elm.relay.anthropic.com` and `maple.relay.anthropic.com` | 443 TCP | Runtime (long-lived connections) |
| `setup`, the setup component | `api.anthropic.com` | 443 TCP | Each run with a [setup token](https://platform.claude.com/docs/en/agents-and-tools/mcp-tunnels/claude-enterprise/limits#tunnel-credentials), including a later CA replacement |
| `mcp-proxy`, the stack’s proxy | Your MCP servers | As configured in your routes | Runtime |
| Helm, cluster nodes, and Docker | `us-docker.pkg.dev` or your own registry mirror | 443 TCP | Install and upgrade |
| cosign | `us-docker.pkg.dev` and `tuf-repo-cdn.sigstore.dev` | 443 TCP | Verification before an install or upgrade |

Your rules depend on how your network filters traffic:

* **By hostname:** Allow the hostnames that your deployment uses. Anthropic gives notice before it adds one.
* **By wildcard:** You can allow `*.relay.anthropic.com` in place of the two tunnel client hostnames, so that an added hostname needs no firewall change.
* **By IP address:** For the connections to Anthropic, allow outbound TCP 443 to the ranges that the [IP addresses](https://platform.claude.com/docs/en/api/ip-addresses) page lists as inbound.
* **Through a forward proxy:** [Set up a forward proxy for the tunnel](https://platform.claude.com/docs/en/agents-and-tools/mcp-tunnels/claude-enterprise/forward-proxy). Only the stack’s connections to Anthropic use it.

## IP allowlist

If your organization has a [Claude IP allowlist](https://support.claude.com/en/articles/13200993-restrict-access-to-claude-with-ip-allowlisting), it applies to connect tokens and setup tokens. An Owner (Owner or Primary Owner) adds the egress address of each cluster, host, or forward proxy.

Anthropic checks the address when setup runs and when a tunnel client connects. For a connected tunnel client, an allowlist change takes effect at its next connection, which happens within 24 hours. If an address is missing, [setup fails with 403](https://platform.claude.com/docs/en/agents-and-tools/mcp-tunnels/claude-enterprise/troubleshooting#setup-fails-with-403) or the [tunnel client logs `HTTP 403 Forbidden`](https://platform.claude.com/docs/en/agents-and-tools/mcp-tunnels/claude-enterprise/troubleshooting#the-tunnel-client-logs-http-403-forbidden).

## Forward proxy settings

For any forward proxy, ask your network team to allow the stack’s [connections to Anthropic](https://platform.claude.com/docs/en/agents-and-tools/mcp-tunnels/claude-enterprise/network-requirements#outbound-connections). Ask for no time or size limit on the tunnel client’s connections, because closing one ends the calls on it.

If the forward proxy intercepts TLS, [choose what the forward proxy inspects](https://platform.claude.com/docs/en/agents-and-tools/mcp-tunnels/claude-enterprise/forward-proxy#choose-what-it-inspects). Ask for the settings under your choice’s heading and for these, which apply to both choices:

* Pass the `anthropic-beta` header unchanged in the setup component’s requests to `api.anthropic.com`.
* Keep the `Authorization` header out of the forward proxy’s logs.
* If you use [Tenant Restrictions](https://support.claude.com/en/articles/13198485-enforce-network-level-access-control-with-tenant-restrictions), keep `api.anthropic.com` under interception, and include the organization that owns the tunnel in the Tenant Restrictions list.

### If you exempt the tunnel client

Exempt `elm.relay.anthropic.com` and `maple.relay.anthropic.com` from interception. Apply the exemption only to the tunnel stack’s egress addresses, so that inspection and Tenant Restrictions still cover other machines.

### If you inspect all connections

The forward proxy can then read both tokens and send its own requests to your MCP servers.

The tunnel client connects over WebSocket to `elm.relay.anthropic.com` and `maple.relay.anthropic.com`, and all calls share the connection. For those hostnames, the forward proxy must do the following:

* Allow the WebSocket upgrade over HTTP/1.1.
* Pass the `Authorization` and `X-Relay-*` headers unchanged.
* Allow binary messages of up to 128 KiB.
* Forward each binary message, ping, and pong with no added delay.

## More on MCP tunnels

<CardGroup cols={2}>
  <Card title="How MCP tunnels work" icon="link" href="https://platform.claude.com/docs/en/agents-and-tools/mcp-tunnels/claude-enterprise/overview">
    Get access and follow a request’s path.
  </Card>

  <Card title="Set up with Helm" icon="rocket" href="https://platform.claude.com/docs/en/agents-and-tools/mcp-tunnels/claude-enterprise/setup">
    Deploy on Kubernetes and test a tool call.
  </Card>

  <Card title="Set up with Docker Compose" icon="rocket" href="https://platform.claude.com/docs/en/agents-and-tools/mcp-tunnels/claude-enterprise/setup-docker-compose">
    Deploy on a Linux host and test a tool call.
  </Card>

  <Card title="Expiry and renewal" icon="clock" href="https://platform.claude.com/docs/en/agents-and-tools/mcp-tunnels/claude-enterprise/maintain">
    Track when tokens and certificates expire.
  </Card>

  <Card title="Migration" icon="code" href="https://platform.claude.com/docs/en/agents-and-tools/mcp-tunnels/claude-enterprise/migration">
    Upgrade a release or leave research preview.
  </Card>

  <Card title="Troubleshooting" icon="tool" href="https://platform.claude.com/docs/en/agents-and-tools/mcp-tunnels/claude-enterprise/troubleshooting">
    Match a symptom or an error to its fix.
  </Card>
</CardGroup>

## More reference

<CardGroup cols={2}>
  <Card title="Configuration" icon="settings" href="https://platform.claude.com/docs/en/agents-and-tools/mcp-tunnels/claude-enterprise/configuration">
    Proxy settings and chart values.
  </Card>

  <Card title="Limits and credentials" icon="list" href="https://platform.claude.com/docs/en/agents-and-tools/mcp-tunnels/claude-enterprise/limits">
    Credential lifetimes and maximums.
  </Card>

  <Card title="Security model" icon="shield" href="https://platform.claude.com/docs/en/agents-and-tools/mcp-tunnels/claude-enterprise/security">
    What a tunnel protects and what remains.
  </Card>

  <Card title="Setup repairs" icon="tool" href="https://platform.claude.com/docs/en/agents-and-tools/mcp-tunnels/claude-enterprise/repairs">
    Run setup again or revoke an unused CA.
  </Card>

  <Card title="Releases" icon="list" href="https://platform.claude.com/docs/en/agents-and-tools/mcp-tunnels/claude-enterprise/releases">
    Versions and digests.
  </Card>

  <Card title="Wrong domain or ID" icon="tool" href="https://platform.claude.com/docs/en/agents-and-tools/mcp-tunnels/claude-enterprise/correct-a-domain-or-id">
    Correct the value that setup stored.
  </Card>
</CardGroup>