---
title: MCP tunnel releases in Claude Enterprise
url: https://platform.claude.com/docs/en/agents-and-tools/mcp-tunnels/claude-enterprise/releases
description: The supported releases with the versions and digests of the Helm chart, the tunnel client image, and the proxy image.
---

Each release of the [tunnel stack](https://platform.claude.com/docs/en/agents-and-tools/mcp-tunnels/claude-enterprise/overview#how-it-works) is listed under its chart version, which `helm list -n mcp-tunnel` shows for an install made with `helm`. On Docker Compose, find your release by the image digests in the deployment directory’s `.env` file.

Before you deploy, [verify the release](https://platform.claude.com/docs/en/agents-and-tools/mcp-tunnels/claude-enterprise/setup#verify-the-release). That step is the same on Helm and Docker Compose. To move an install to a later release, follow [Upgrade to a new release](https://platform.claude.com/docs/en/agents-and-tools/mcp-tunnels/claude-enterprise/migration#upgrade-to-a-new-release).

If you already have a research preview tunnel in claude.ai, first read [Upgrading from research preview](https://platform.claude.com/docs/en/agents-and-tools/mcp-tunnels/claude-enterprise/migration#upgrading-from-research-preview). The page for such a tunnel shows a **Beta** badge or **Beta token**, or has no **Connect tokens** section.

## Supported releases

Anthropic supports Helm chart 3.0.0 and later. It also supports the images of those releases. Anthropic gives notice before it raises this minimum.

## 3.0.0

Released December 15, 2026. This is the first published release of Helm chart 3 and of the [reference Docker Compose file](https://platform.claude.com/docs/en/agents-and-tools/mcp-tunnels/claude-enterprise/setup-docker-compose#write-docker-compose-yaml).

| Component | Name | Version | Digest |
| ----- | ----- | ----- | ----- |
| Helm chart | `tunnel` | `3.0.0` | `sha256:0a37c8cdadc366611c92db24d0c13bb616484d036acf7454b1d275fe9d92aa17` |
| Proxy image, which also runs the setup component | `tunnel-gateway` | `v1.0.0` | `sha256:c146ff0fe686494319ef97252d598165e0ae04f75ab0be15b1639bb4db176593` |
| Tunnel client image | `tunnel-client` | `v0.4.9` | `sha256:c2c8d7e0b49f5cd892d76e9912d87a7c543d929425637d7d2fa7a57d1444f94b` |

The images are for `linux/amd64` and `linux/arm64`. A certificate authority (CA) that the setup component creates uses ECDSA P-384.

## More on MCP tunnels

<CardGroup cols={2}>
  <Card title="How MCP tunnels work" icon="link" href="https://platform.claude.com/docs/en/agents-and-tools/mcp-tunnels/claude-enterprise/overview">
    Get access and follow a request’s path.
  </Card>

  <Card title="Set up with Helm" icon="rocket" href="https://platform.claude.com/docs/en/agents-and-tools/mcp-tunnels/claude-enterprise/setup">
    Deploy on Kubernetes and test a tool call.
  </Card>

  <Card title="Set up with Docker Compose" icon="rocket" href="https://platform.claude.com/docs/en/agents-and-tools/mcp-tunnels/claude-enterprise/setup-docker-compose">
    Deploy on a Linux host and test a tool call.
  </Card>

  <Card title="Expiry and renewal" icon="clock" href="https://platform.claude.com/docs/en/agents-and-tools/mcp-tunnels/claude-enterprise/maintain">
    Track when tokens and certificates expire.
  </Card>

  <Card title="Migration" icon="code" href="https://platform.claude.com/docs/en/agents-and-tools/mcp-tunnels/claude-enterprise/migration">
    Upgrade a release or leave research preview.
  </Card>

  <Card title="Troubleshooting" icon="tool" href="https://platform.claude.com/docs/en/agents-and-tools/mcp-tunnels/claude-enterprise/troubleshooting">
    Match a symptom or an error to its fix.
  </Card>
</CardGroup>

## More reference

<CardGroup cols={2}>
  <Card title="Configuration" icon="settings" href="https://platform.claude.com/docs/en/agents-and-tools/mcp-tunnels/claude-enterprise/configuration">
    Proxy settings and chart values.
  </Card>

  <Card title="Network requirements" icon="link" href="https://platform.claude.com/docs/en/agents-and-tools/mcp-tunnels/claude-enterprise/network-requirements">
    Hostnames, ports, and forward proxy settings.
  </Card>

  <Card title="Limits and credentials" icon="list" href="https://platform.claude.com/docs/en/agents-and-tools/mcp-tunnels/claude-enterprise/limits">
    Credential lifetimes and maximums.
  </Card>

  <Card title="Security model" icon="shield" href="https://platform.claude.com/docs/en/agents-and-tools/mcp-tunnels/claude-enterprise/security">
    What a tunnel protects and what remains.
  </Card>

  <Card title="Setup repairs" icon="tool" href="https://platform.claude.com/docs/en/agents-and-tools/mcp-tunnels/claude-enterprise/repairs">
    Run setup again or revoke an unused CA.
  </Card>

  <Card title="Wrong domain or ID" icon="tool" href="https://platform.claude.com/docs/en/agents-and-tools/mcp-tunnels/claude-enterprise/correct-a-domain-or-id">
    Correct the value that setup stored.
  </Card>
</CardGroup>