---
title: MCP tunnel security model in Claude Enterprise
url: https://platform.claude.com/docs/en/agents-and-tools/mcp-tunnels/claude-enterprise/security
description: What protects a request through an MCP tunnel, which threats remain, and what your organization is responsible for.
---

An MCP tunnel protects traffic between Anthropic and the [tunnel stack](https://platform.claude.com/docs/en/agents-and-tools/mcp-tunnels/claude-enterprise/overview#how-it-works) in your network.

## Data path and protection layers

When a member uses an MCP server from Claude, the data makes three hops:

1. **Between the member’s app and Anthropic:** Tool arguments and results travel through Anthropic’s content delivery network (CDN) like any other Claude request or response.
2. **Between Anthropic and your proxy:** The request crosses the CDN and reaches your proxy through the tunnel client’s connection.
3. **Between your proxy and the MCP server:** The proxy decrypts the request and forwards it along a route. An `http://` route leaves this hop unencrypted.

These layers protect a request:

| Layer | What it is | Protects against |
| ----- | ----- | ----- |
| Outbound connection | TLS from the tunnel client, authenticated with a connect token | Clients without a valid token receiving your tunnel’s requests |
| TLS session | Encryption from Anthropic to your proxy through the tunnel | Networks and systems between Anthropic and your proxy reading or changing MCP payloads |
| OAuth | Sign-in on each MCP server | Unauthorized use of MCP tools by traffic that has reached the server |

Anthropic also restricts tunnel access, which stops callers on the internet. [Impersonation threats](https://platform.claude.com/docs/en/agents-and-tools/mcp-tunnels/claude-enterprise/security#impersonation-threats-that-remain) and [other threats](https://platform.claude.com/docs/en/agents-and-tools/mcp-tunnels/claude-enterprise/security#other-threats-that-remain) remain.

In the TLS session, Anthropic verifies your proxy’s server certificate against the tunnel’s certificate authority (CA) certificates that aren’t revoked or expired. It doesn’t connect to a tunnel that has no CA certificate. The private keys of the CA and the server certificate stay with you.

After setup, revoke the setup token ([revocation on Helm](https://platform.claude.com/docs/en/agents-and-tools/mcp-tunnels/claude-enterprise/setup#revoke-the-setup-token) or [revocation on Docker Compose](https://platform.claude.com/docs/en/agents-and-tools/mcp-tunnels/claude-enterprise/setup-docker-compose#revoke-the-setup-token)). [Tunnel credentials](https://platform.claude.com/docs/en/agents-and-tools/mcp-tunnels/claude-enterprise/limits#tunnel-credentials) lists the upkeep of a connect token and a setup token and what each allows.

## Authentication on each server

Require OAuth on each MCP server, as the [MCP authorization specification](https://modelcontextprotocol.io/specification/2025-11-25/basic/authorization) describes. Check whether you also need to [set up OAuth sign-in](https://platform.claude.com/docs/en/agents-and-tools/mcp-tunnels/claude-enterprise/oauth) through the tunnel.

The tunnel doesn’t authenticate to your MCP servers, and Claude can call a route on behalf of any member. To limit which members use a server, restrict access on that server. The proxy doesn’t authenticate its caller, so any process that can reach it can reach your MCP servers.

A route exposes each path on its internal host and port. Require authentication on each path. If an endpoint must work without authentication, place it by its kind:

* **OAuth metadata, token, or registration endpoint:** It can stay open on the route’s port.
* **Any other endpoint, such as health, metrics, or an MCP server with no sign-in:** Keep it on a port that has no route.

## What the TLS session protects

The TLS session protects only the hop between Anthropic and your proxy, which carries the MCP requests and the credentials in them. On that hop, it prevents these threats:

* **Reading with a stolen connect token:** Someone who has only a connect token can’t read your requests but can divert them.
* **Reading in transit:** A system that only forwards or logs this hop, such as the CDN, can’t read the requests or their credentials there. The CDN can still [read tool data on the first hop](https://platform.claude.com/docs/en/agents-and-tools/mcp-tunnels/claude-enterprise/security#other-threats-that-remain).
* **Delivery to another customer:** A routing fault can’t send a request to another customer’s proxy.

### Impersonation threats that remain

The TLS session doesn’t stop an attacker who impersonates your proxy. With any of these sets of credentials, an attacker can run a proxy that Anthropic trusts and read your requests, including OAuth tokens:

| Credentials | Why they’re enough |
| ----- | ----- |
| A connect token and a setup token | The attacker can add their own CA. |
| A connect token and a private key | The key can be your CA’s or your server certificate’s. |
| An Owner’s account | An Owner (Owner or Primary Owner) can create both tokens, so their claude.ai session alone is enough. |

A compromised CDN can steal both tokens in transit or steal an Owner’s claude.ai session. The TLS session doesn’t stop that CDN from adding its own CA and receiving your requests.

<Warning>
  If one kind of token could be exposed, [respond to the leak](https://platform.claude.com/docs/en/agents-and-tools/mcp-tunnels/claude-enterprise/respond-to-a-leak). For both tokens, a private key, or an Owner’s account, [respond to a compromise](https://platform.claude.com/docs/en/agents-and-tools/mcp-tunnels/claude-enterprise/respond-to-a-compromise).
</Warning>

### Other threats that remain

The TLS session doesn’t prevent these threats:

| Threat | Details |
| ----- | ----- |
| Reading tool data | The CDN can read tool arguments and results between a member’s app and Anthropic. |
| Reading credentials | The CDN can also read a credential that you send to Anthropic, such as a token for your MCP server or an OAuth client secret. |
| Dropped requests | A system between Anthropic and your proxy can drop traffic. |
| Diverted requests | Someone who has only a connect token can divert requests to their own tunnel client, and the requests can fail. |
| Injected requests | A system between Anthropic and your proxy can send its own requests to the proxy, despite the restriction on tunnel access. The TLS session doesn’t prove that a request comes from Anthropic, so each MCP server must authenticate its callers. |
| Callers in your network | The proxy [doesn’t authenticate its caller](https://platform.claude.com/docs/en/agents-and-tools/mcp-tunnels/claude-enterprise/security#require-authentication). |
| Unencrypted routes | If your network needs encryption past the proxy, use `https://` routes, which need a CA setting in the [proxy settings](https://platform.claude.com/docs/en/agents-and-tools/mcp-tunnels/claude-enterprise/configuration#proxy-settings). |

## Tunnel change monitoring

Watch for a CA that you didn’t add, because Anthropic sends no email about a CA change. A CA stays trusted after you revoke the token that added it, until an Owner revokes the CA.

An added CA appears on the tunnel’s page in [**Organization settings > Tunnels**](https://claude.ai/admin-settings/tunnels), and in the [Compliance API](https://platform.claude.com/docs/en/manage-claude/compliance-api) if that’s turned on. Both records reach you through the CDN.

With the Compliance API, alert on these activities:

| Activity | Change |
| ----- | ----- |
| `tunnel_certificate_added`, `tunnel_certificate_revoked` | A CA was added or revoked |
| `tunnel_token_minted`, `tunnel_token_revoked` | A token of either kind was created or revoked |
| `tunnel_archived` | A tunnel was archived |

Don’t rely on alerts alone. After setup and on a schedule, check the tunnel’s CAs:

<Steps>
  <Step title="List the CAs in use">
    [Print the CA fingerprint](https://platform.claude.com/docs/en/agents-and-tools/mcp-tunnels/claude-enterprise/check-a-tunnel#print-the-ca-fingerprint) of each install of the tunnel, including stopped ones and any that share a cluster or host. Use each install’s own name and cluster context on Helm or its own deployment directory on Docker Compose. An added host uses its first host’s CA.
  </Step>

  <Step title="Compare the list with the tunnel’s page">
    Compare the fingerprints with **Certificates** on the tunnel’s page.
  </Step>

  <Step title="Resolve any CA that nobody can account for">
    If nobody can account for a listed CA, work with an Owner to follow [Revoke an unused certificate](https://platform.claude.com/docs/en/agents-and-tools/mcp-tunnels/claude-enterprise/repairs#revoke-an-unused-certificate), which first rules out an old CA that an install still serves. If the CA is still unexplained after that check, also [respond to a compromised MCP tunnel](https://platform.claude.com/docs/en/agents-and-tools/mcp-tunnels/claude-enterprise/respond-to-a-compromise), even if the Owner revoked it.
  </Step>
</Steps>

## Shared responsibility

Anthropic is responsible for these tasks:

* Restricting tunnel access so that only Anthropic can send requests
* Validating your server certificate against your CA before sending requests to your proxy
* Sending Claude’s requests only to tunnels that your organization owns

Your organization is responsible for all content and traffic that transits your tunnel and for these tasks:

* Securing the connect token, the setup token, and the TLS private keys with your secrets-management controls
* Replacing the connect token, the server certificate, and the CA in time, as [Track expiry dates](https://platform.claude.com/docs/en/agents-and-tools/mcp-tunnels/claude-enterprise/maintain#track-expiry-dates) lists
* Requiring OAuth on each MCP server
* Limiting each MCP server to the tools that its purpose requires
* Restricting network access to the proxy and the MCP servers
* Notifying your Anthropic account team if you suspect a compromise

## Tunnel data and encryption keys

When a tunnel client connects, it sends Anthropic this data:

* The tunnel ID
* The names that you gave your routes, such as `docs`
* The versions of the tunnel client and the proxy
* The version of the chart, if you deploy with Helm

If you use [customer-managed encryption keys](https://platform.claude.com/docs/en/manage-claude/cmek), your key encrypts the tunnel names and CA certificates that you add while the key is active. Anthropic’s key encrypts this data:

* The names of your tokens
* Certificate fingerprints
* [Connector URLs](https://claude.com/docs/connectors/custom/add-unlisted#add-a-connector-by-url)

MCP requests and responses follow the [key coverage of the Claude product](https://platform.claude.com/docs/en/manage-claude/cmek-coverage-claude-enterprise) that sends them.

## More on MCP tunnels

<CardGroup cols={2}>
  <Card title="How MCP tunnels work" icon="link" href="https://platform.claude.com/docs/en/agents-and-tools/mcp-tunnels/claude-enterprise/overview">
    Get access and follow a request’s path.
  </Card>

  <Card title="Set up with Helm" icon="rocket" href="https://platform.claude.com/docs/en/agents-and-tools/mcp-tunnels/claude-enterprise/setup">
    Deploy on Kubernetes and test a tool call.
  </Card>

  <Card title="Set up with Docker Compose" icon="rocket" href="https://platform.claude.com/docs/en/agents-and-tools/mcp-tunnels/claude-enterprise/setup-docker-compose">
    Deploy on a Linux host and test a tool call.
  </Card>

  <Card title="Expiry and renewal" icon="clock" href="https://platform.claude.com/docs/en/agents-and-tools/mcp-tunnels/claude-enterprise/maintain">
    Track when tokens and certificates expire.
  </Card>

  <Card title="Migration" icon="code" href="https://platform.claude.com/docs/en/agents-and-tools/mcp-tunnels/claude-enterprise/migration">
    Upgrade a release or leave research preview.
  </Card>

  <Card title="Troubleshooting" icon="tool" href="https://platform.claude.com/docs/en/agents-and-tools/mcp-tunnels/claude-enterprise/troubleshooting">
    Match a symptom or an error to its fix.
  </Card>
</CardGroup>

## More reference

<CardGroup cols={2}>
  <Card title="Configuration" icon="settings" href="https://platform.claude.com/docs/en/agents-and-tools/mcp-tunnels/claude-enterprise/configuration">
    Proxy settings and chart values.
  </Card>

  <Card title="Network requirements" icon="link" href="https://platform.claude.com/docs/en/agents-and-tools/mcp-tunnels/claude-enterprise/network-requirements">
    Hostnames, ports, and forward proxy settings.
  </Card>

  <Card title="Limits and credentials" icon="list" href="https://platform.claude.com/docs/en/agents-and-tools/mcp-tunnels/claude-enterprise/limits">
    Credential lifetimes and maximums.
  </Card>

  <Card title="Setup repairs" icon="tool" href="https://platform.claude.com/docs/en/agents-and-tools/mcp-tunnels/claude-enterprise/repairs">
    Run setup again or revoke an unused CA.
  </Card>

  <Card title="Releases" icon="list" href="https://platform.claude.com/docs/en/agents-and-tools/mcp-tunnels/claude-enterprise/releases">
    Versions and digests.
  </Card>

  <Card title="Wrong domain or ID" icon="tool" href="https://platform.claude.com/docs/en/agents-and-tools/mcp-tunnels/claude-enterprise/correct-a-domain-or-id">
    Correct the value that setup stored.
  </Card>
</CardGroup>