---
title: MCP tunnel setup repairs in Claude Enterprise
url: https://platform.claude.com/docs/en/agents-and-tools/mcp-tunnels/claude-enterprise/repairs
description: Steps to run setup again or with a new token, revoke an unused CA, and switch to a CA that setup added.
---

Run setup or revoke a certificate authority (CA) only when a step or fix sends you here. An Owner (Owner or Primary Owner) opens the tunnel’s page from [**Organization settings > Tunnels**](https://claude.ai/admin-settings/tunnels) in claude.ai.

For a research preview tunnel in claude.ai (its page shows a **Beta** badge or **Beta token**, or has no **Connect tokens** section), these instructions apply only on release 3.0.0 or later. On an earlier release, follow [Upgrading from research preview](https://platform.claude.com/docs/en/agents-and-tools/mcp-tunnels/claude-enterprise/migration#upgrading-from-research-preview) or contact your Anthropic account team.

Unless a step says otherwise, these rules apply:

* **Helm:** Commands use `values.yaml` and the name `mcp-tunnel`.
* **Docker Compose:** Commands run in the install’s deployment directory.
* **An install with [another install name](https://platform.claude.com/docs/en/agents-and-tools/mcp-tunnels/claude-enterprise/configuration#use-another-name):** Use that name in place of `mcp-tunnel` in each of its steps and commands, including on linked pages.
* **Argo CD or `kubectl apply` (including Kustomize):** Follow the Helm instructions wherever your tool has none of its own.

## Create a lost Docker Compose data directory again

If all of `data/` was lost, how you get it back depends on whether you have a current backup.

### Restore a backup

If all of `data/` was lost on Docker Compose and you have a current [backup of `data/`](https://platform.claude.com/docs/en/agents-and-tools/mcp-tunnels/claude-enterprise/setup-docker-compose#protect-the-data-directory), follow these steps:

<Steps>
  <Step title="Restore the directory">
    Restore `data/` with the same owner and mode.
  </Step>

  <Step title="Update the server certificate">
    The restored server certificate can be expired, so use the first case that matches:

    * **Your own server certificate:** Copy the current one with the copy command in [Set up the certificates](https://platform.claude.com/docs/en/agents-and-tools/mcp-tunnels/claude-enterprise/setup-docker-compose#set-up-the-certificates).
    * **An added host:** [Copy the certificate](https://platform.claude.com/docs/en/agents-and-tools/mcp-tunnels/claude-enterprise/several-installs#copy-a-new-certificate) from the first host.
    * **The first host:** From the deployment directory, run the [renewal command](https://platform.claude.com/docs/en/agents-and-tools/mcp-tunnels/claude-enterprise/setup-docker-compose#schedule-certificate-renewal), `docker compose run --rm -T setup renew-cert --output=dir:/data --renew-before=720h`.
  </Step>

  <Step title="Create the containers again">
    [Create both containers again](https://platform.claude.com/docs/en/agents-and-tools/mcp-tunnels/claude-enterprise/apply-a-change#apply-a-change).
  </Step>
</Steps>

### Rebuild without a backup

Without a current backup, follow these steps to rebuild `data/`:

<Steps>
  <Step title="Create the directory">
    Run `sudo install -d -m 0700 -o 65532 -g 65532 data`.
  </Step>

  <Step title="Store the connect token">
    [Store your connect token again](https://platform.claude.com/docs/en/agents-and-tools/mcp-tunnels/claude-enterprise/setup-docker-compose#start-the-stack), but don’t start the stack.
  </Step>

  <Step title="Put the certificates back">
    Use the case that fits:

    * On the first host, copy your own CA with the command in [Set up the certificates](https://platform.claude.com/docs/en/agents-and-tools/mcp-tunnels/claude-enterprise/setup-docker-compose#set-up-the-certificates).
    * With your own server certificate, use the copy command in [Set up the certificates](https://platform.claude.com/docs/en/agents-and-tools/mcp-tunnels/claude-enterprise/setup-docker-compose#set-up-the-certificates) on any host.
    * With a CA that setup created, [run setup with a new token](https://platform.claude.com/docs/en/agents-and-tools/mcp-tunnels/claude-enterprise/repairs#run-setup-with-a-new-token) on the first host.
    * On an added host, unless you use your own server certificate, [copy the certificate](https://platform.claude.com/docs/en/agents-and-tools/mcp-tunnels/claude-enterprise/several-installs#copy-a-new-certificate) from the first host instead.
  </Step>

  <Step title="Create the containers again">
    Skip this step if [Switch to a CA that setup added](https://platform.claude.com/docs/en/agents-and-tools/mcp-tunnels/claude-enterprise/repairs#switch-to-a-new-ca) already did it. Otherwise, after setup passes or after the copy, [create both containers again](https://platform.claude.com/docs/en/agents-and-tools/mcp-tunnels/claude-enterprise/apply-a-change#apply-a-change).
  </Step>

  <Step title="Revoke a replaced connect token">
    If the token is new, have an Owner [revoke the old token](https://platform.claude.com/docs/en/agents-and-tools/mcp-tunnels/claude-enterprise/replace-a-connect-token#revoke-the-old-token).
  </Step>
</Steps>

## Run setup again

Setup doesn’t run if your [certificate option](https://platform.claude.com/docs/en/agents-and-tools/mcp-tunnels/claude-enterprise/certificates#choose-who-creates-the-certificates) is your own server certificate, which `kubectl apply` requires. If setup needs a token, such as to add its CA to the tunnel, and has none that is valid, [run setup with a new token](https://platform.claude.com/docs/en/agents-and-tools/mcp-tunnels/claude-enterprise/repairs#run-setup-with-a-new-token) instead.

<Warning>
  Keep the `mcp-tunnel` Secret on Helm and Argo CD, and keep `data/` on Docker Compose. They can hold a CA already on the tunnel, which setup keeps.
</Warning>

To run setup again, follow the tab for your deployment tool.

<Tabs>
  <Tab title="Helm">
    * **The first install failed:** If `helm history mcp-tunnel -n mcp-tunnel` shows only a failed revision 1, run `helm uninstall mcp-tunnel -n mcp-tunnel`, which keeps that Secret. Then, [install the chart](https://platform.claude.com/docs/en/agents-and-tools/mcp-tunnels/claude-enterprise/setup#install-the-chart) again.
    * **An upgrade failed:** Leave the release installed, and run the same `helm upgrade` again.
    * **Any other case:** Leave the release installed, and [apply the change](https://platform.claude.com/docs/en/agents-and-tools/mcp-tunnels/claude-enterprise/apply-a-change#apply-a-change). With your own CA, add `--set setup.force=true` after `-f values.yaml` to run setup.
  </Tab>

  <Tab title="Argo CD">
    1. Set `setup.skip: false`.
    2. Start a full sync. After a failed sync, start it as in [An Argo CD sync fails at setup](https://platform.claude.com/docs/en/agents-and-tools/mcp-tunnels/claude-enterprise/troubleshooting#an-argo-cd-sync-fails-at-setup).
    3. With your own CA, set `setup.skip` back to `true`.
  </Tab>

  <Tab title="Docker Compose">
    Run setup only on the [first host](https://platform.claude.com/docs/en/agents-and-tools/mcp-tunnels/claude-enterprise/several-installs#first-host). On an added host, it can add a second CA to the tunnel and replace that host’s certificate.

    If setup needs no token, as with your own CA, run only `docker compose run --rm -T setup`. Otherwise, or if you got a new setup token, use the following command.

    From the deployment directory, run the setup component, which writes its CA and the proxy’s server certificate to `data/` and keeps a CA that it finds there. Paste the setup token at the prompt.

    ```bash
    (
      printf 'Setup token: '; read -rs API_TOKEN; echo
      export API_TOKEN
      docker compose run --rm -T -e API_TOKEN setup </dev/null
    )
    ```

    The log ends with `init completed successfully`.
  </Tab>
</Tabs>

When setup passes, finish any install or procedure that it interrupted. If setup passes and interrupted nothing, check whether to [switch to a CA that setup added](https://platform.claude.com/docs/en/agents-and-tools/mcp-tunnels/claude-enterprise/repairs#switch-to-a-new-ca).

## Run setup with a new token

To replace a setup token that is missing or that setup failed with, follow these steps:

<Steps>
  <Step title="Get a setup token">
    Ask an Owner to create a [setup token](https://platform.claude.com/docs/en/agents-and-tools/mcp-tunnels/claude-enterprise/limits#tunnel-credentials) for this tunnel under **Setup tokens**.
  </Step>

  <Step title="Store the token on Helm">
    Skip this step on Docker Compose, where setup prompts for the token. If the old Secret holds the wrong credential, first record which one.

    Create the setup token’s Secret, and paste the token at the prompt.

    ```bash
    kubectl -n mcp-tunnel delete secret tunnel-setup --ignore-not-found
    (
      printf 'Setup token: '; read -rs TOKEN; echo
      [ -n "$TOKEN" ] && printf %s "$TOKEN" |
        kubectl -n mcp-tunnel create secret generic tunnel-setup \
          --from-file=setup-token=/dev/stdin
    )
    ```

    `kubectl` prints `secret/tunnel-setup created`.
  </Step>

  <Step title="Run setup">
    Setup doesn’t run if your [certificate option](https://platform.claude.com/docs/en/agents-and-tools/mcp-tunnels/claude-enterprise/certificates#choose-who-creates-the-certificates) is your own server certificate, which `kubectl apply` requires. If the new token fails the same way, contact your Anthropic account team.

    <Warning>
      Keep the `mcp-tunnel` Secret on Helm and Argo CD, and keep `data/` on Docker Compose. They can hold a CA already on the tunnel, which setup keeps.
    </Warning>

    To run setup again, follow the tab for your deployment tool.

    <Tabs>
      <Tab title="Helm">
        * **The first install failed:** If `helm history mcp-tunnel -n mcp-tunnel` shows only a failed revision 1, run `helm uninstall mcp-tunnel -n mcp-tunnel`, which keeps that Secret. Then, [install the chart](https://platform.claude.com/docs/en/agents-and-tools/mcp-tunnels/claude-enterprise/setup#install-the-chart) again.
        * **An upgrade failed:** Leave the release installed, and run the same `helm upgrade` again.
        * **Any other case:** Leave the release installed, and [apply the change](https://platform.claude.com/docs/en/agents-and-tools/mcp-tunnels/claude-enterprise/apply-a-change#apply-a-change). With your own CA, add `--set setup.force=true` after `-f values.yaml` to run setup.
      </Tab>

      <Tab title="Argo CD">
        1. Set `setup.skip: false`.
        2. Start a full sync. After a failed sync, start it as in [An Argo CD sync fails at setup](https://platform.claude.com/docs/en/agents-and-tools/mcp-tunnels/claude-enterprise/troubleshooting#an-argo-cd-sync-fails-at-setup).
        3. With your own CA, set `setup.skip` back to `true`.
      </Tab>

      <Tab title="Docker Compose">
        Run setup only on the [first host](https://platform.claude.com/docs/en/agents-and-tools/mcp-tunnels/claude-enterprise/several-installs#first-host). On an added host, it can add a second CA to the tunnel and replace that host’s certificate.

        If setup needs no token, as with your own CA, run only `docker compose run --rm -T setup`. Otherwise, or if you got a new setup token, use the following command.

        From the deployment directory, run the setup component, which writes its CA and the proxy’s server certificate to `data/` and keeps a CA that it finds there. Paste the setup token at the prompt.

        ```bash
        (
          printf 'Setup token: '; read -rs API_TOKEN; echo
          export API_TOKEN
          docker compose run --rm -T -e API_TOKEN setup </dev/null
        )
        ```

        The log ends with `init completed successfully`.
      </Tab>
    </Tabs>

    When setup passes, finish any install or procedure that it interrupted. Then, do the next step.
  </Step>

  <Step title="Revoke the token">
    Do this step when setup passes.

    Have an Owner revoke each setup token that you got for this install (under **Setup tokens**), unless it’s already revoked. On Helm, delete any `tunnel-setup` Secret.

    If setup added a CA, or the procedure that sent you here goes on to serve a new certificate, [check the tunnel’s CAs](https://platform.claude.com/docs/en/agents-and-tools/mcp-tunnels/claude-enterprise/security#monitor-changes) after that certificate is served. Otherwise, check them now.
  </Step>
</Steps>

An API key or token that you stored by mistake stays valid. If it’s a connect token that an install uses, [replace the connect token](https://platform.claude.com/docs/en/agents-and-tools/mcp-tunnels/claude-enterprise/replace-a-connect-token) instead of revoking it. Otherwise, revoking it cuts off its other uses, so check for them, then have it revoked. A setup token that belongs to another tunnel is on that tunnel’s page.

Then, unless setup interrupted a CA replacement, check whether to [switch to a CA that setup added](https://platform.claude.com/docs/en/agents-and-tools/mcp-tunnels/claude-enterprise/repairs#switch-to-a-new-ca).

## Revoke an unused certificate

Revoke a CA only after you find that no install uses it:

<Steps>
  <Step title="List the CAs in use">
    [Print the CA fingerprint](https://platform.claude.com/docs/en/agents-and-tools/mcp-tunnels/claude-enterprise/check-a-tunnel#print-the-ca-fingerprint) of each install of the tunnel, including stopped ones and any that share a cluster or host. Use each install’s own name and cluster context on Helm or its own deployment directory on Docker Compose. An added host uses its first host’s CA.
  </Step>

  <Step title="Add an old CA that is still served">
    The proxy can use an old CA that the command doesn’t print. Add the old fingerprint from your records in either case:

    * A CA replacement failed or isn’t finished, or a CA was lost, and a proxy, including one on an added host, might still serve the old server certificate.
    * An install that has ever connected to this tunnel prints either nothing or a fingerprint that an Owner doesn’t find under **Certificates**.

    If you went back to the old CA, and a proxy, including one on an added host, might still serve a certificate from the new one, add the new CA’s fingerprint.

    Instead of adding the new CA’s fingerprint, you can first finish going back to the old CA on each host.

    If a case applies and you have no record, revoke nothing and contact your Anthropic account team.
  </Step>

  <Step title="Compare and revoke">
    <Warning>
      When a CA is revoked, requests fail immediately on any install that still uses it, until an Owner adds it again or you replace it.
    </Warning>

    Revoke a CA only when no replacement is under way and each install passes a [tool call test](https://platform.claude.com/docs/en/agents-and-tools/mcp-tunnels/claude-enterprise/check-a-tunnel#test-the-tunnel-with-a-tool-call) on the CA that stays. If an install’s CA is revoked or expired, or the install serves no requests, it needs no test, but its CA stays on your list. A replacement that stopped at the [limit of two CAs](https://platform.claude.com/docs/en/agents-and-tools/mcp-tunnels/claude-enterprise/limits#tunnel-limits) isn’t under way.

    Have an Owner compare your list with the CAs under **Certificates** that aren’t revoked:

    * **A CA isn’t on your list:** The Owner revokes it.
    * **Each is on your list:** Revoke nothing.

    To make room when each is on your list, [remove a cluster or host](https://platform.claude.com/docs/en/agents-and-tools/mcp-tunnels/claude-enterprise/several-installs#remove-one-cluster-or-host) whose CA no other install shares. If none fits, or the tunnel has one install, contact your Anthropic account team.
  </Step>
</Steps>

If nobody can account for a CA under **Certificates**, also [respond to a compromised tunnel](https://platform.claude.com/docs/en/agents-and-tools/mcp-tunnels/claude-enterprise/respond-to-a-compromise), even if the Owner revoked it. One entry for a CA that an install lost is accounted for, unless its key could be exposed.

## Switch to a CA that setup added

If the install worked before and an Owner finds that setup added a new CA under **Certificates**, the stored CA was lost. With OpenSSL 3, switch to the new CA in the cluster or on the [first host](https://platform.claude.com/docs/en/agents-and-tools/mcp-tunnels/claude-enterprise/several-installs#first-host):

<Steps>
  <Step title="Serve the new certificate">
    Check that the stored CA signed the stored server certificate. Continue only if the check prints `OK`. Otherwise, revoke nothing.

    <Tabs>
      <Tab title="Helm">
        The first command overwrites any `ca.crt` in the current directory.

        ```bash
        kubectl -n mcp-tunnel get secret mcp-tunnel -o jsonpath='{.data.ca\.crt}' | base64 -d > ca.crt
        kubectl -n mcp-tunnel get secret mcp-tunnel -o jsonpath='{.data.tls\.crt}' | base64 -d |
          openssl verify -no-CApath -no-CAstore -CAfile ca.crt &&
          kubectl -n mcp-tunnel rollout restart deployment/mcp-tunnel &&
          kubectl -n mcp-tunnel rollout status deployment/mcp-tunnel
        ```
      </Tab>

      <Tab title="Docker Compose">
        Run the check.

        ```bash
        sudo openssl verify -no-CApath -no-CAstore -CAfile data/ca.crt data/tls.crt
        ```

        From the deployment directory, rerun `docker compose logs --since 1h mcp-proxy` until it shows `TLS certificate reloaded` with a time after setup ran. If that line is missing after 2 minutes, [create the proxy and tunnel client containers again](https://platform.claude.com/docs/en/agents-and-tools/mcp-tunnels/claude-enterprise/apply-a-change#apply-a-change) instead.

        If you added hosts, [copy the new certificate to each one](https://platform.claude.com/docs/en/agents-and-tools/mcp-tunnels/claude-enterprise/several-installs#copy-a-new-certificate).
      </Tab>
    </Tabs>
  </Step>

  <Step title="Check the new CA">
    [Print the CA fingerprint](https://platform.claude.com/docs/en/agents-and-tools/mcp-tunnels/claude-enterprise/check-a-tunnel#print-the-ca-fingerprint), and have an Owner compare it with the CA that setup added. If they don’t match, revoke nothing, and [replace the CA that setup created](https://platform.claude.com/docs/en/agents-and-tools/mcp-tunnels/claude-enterprise/replace-the-ca#replace-the-ca-that-setup-created).

    Otherwise, wait until no old pod is left (Helm) and each added host has the new server certificate (Docker Compose). Then, [test the tunnel with a tool call](https://platform.claude.com/docs/en/agents-and-tools/mcp-tunnels/claude-enterprise/check-a-tunnel#test-the-tunnel-with-a-tool-call).
  </Step>

  <Step title="Revoke the old CA and the setup token">
    When the test passes, follow [Revoke an unused certificate](https://platform.claude.com/docs/en/agents-and-tools/mcp-tunnels/claude-enterprise/repairs#revoke-an-unused-certificate), where the old CA is the one missing from your list.

    Have an Owner revoke each setup token that you got for this install (under **Setup tokens**), unless it’s already revoked. On Helm, delete any `tunnel-setup` Secret.
  </Step>
</Steps>

## More on MCP tunnels

<CardGroup cols={2}>
  <Card title="How MCP tunnels work" icon="link" href="https://platform.claude.com/docs/en/agents-and-tools/mcp-tunnels/claude-enterprise/overview">
    Get access and follow a request’s path.
  </Card>

  <Card title="Set up with Helm" icon="rocket" href="https://platform.claude.com/docs/en/agents-and-tools/mcp-tunnels/claude-enterprise/setup">
    Deploy on Kubernetes and test a tool call.
  </Card>

  <Card title="Set up with Docker Compose" icon="rocket" href="https://platform.claude.com/docs/en/agents-and-tools/mcp-tunnels/claude-enterprise/setup-docker-compose">
    Deploy on a Linux host and test a tool call.
  </Card>

  <Card title="Expiry and renewal" icon="clock" href="https://platform.claude.com/docs/en/agents-and-tools/mcp-tunnels/claude-enterprise/maintain">
    Track when tokens and certificates expire.
  </Card>

  <Card title="Migration" icon="code" href="https://platform.claude.com/docs/en/agents-and-tools/mcp-tunnels/claude-enterprise/migration">
    Upgrade a release or leave research preview.
  </Card>

  <Card title="Troubleshooting" icon="tool" href="https://platform.claude.com/docs/en/agents-and-tools/mcp-tunnels/claude-enterprise/troubleshooting">
    Match a symptom or an error to its fix.
  </Card>
</CardGroup>

## More reference

<CardGroup cols={2}>
  <Card title="Configuration" icon="settings" href="https://platform.claude.com/docs/en/agents-and-tools/mcp-tunnels/claude-enterprise/configuration">
    Proxy settings and chart values.
  </Card>

  <Card title="Network requirements" icon="link" href="https://platform.claude.com/docs/en/agents-and-tools/mcp-tunnels/claude-enterprise/network-requirements">
    Hostnames, ports, and forward proxy settings.
  </Card>

  <Card title="Limits and credentials" icon="list" href="https://platform.claude.com/docs/en/agents-and-tools/mcp-tunnels/claude-enterprise/limits">
    Credential lifetimes and maximums.
  </Card>

  <Card title="Security model" icon="shield" href="https://platform.claude.com/docs/en/agents-and-tools/mcp-tunnels/claude-enterprise/security">
    What a tunnel protects and what remains.
  </Card>

  <Card title="Releases" icon="list" href="https://platform.claude.com/docs/en/agents-and-tools/mcp-tunnels/claude-enterprise/releases">
    Versions and digests.
  </Card>

  <Card title="Wrong domain or ID" icon="tool" href="https://platform.claude.com/docs/en/agents-and-tools/mcp-tunnels/claude-enterprise/correct-a-domain-or-id">
    Correct the value that setup stored.
  </Card>
</CardGroup>