---
title: MCP tunnel stack configuration in Claude Enterprise
url: https://platform.claude.com/docs/en/agents-and-tools/mcp-tunnels/claude-enterprise/configuration
description: Proxy settings, Helm chart values, upgrade options, registries and images, install names, and Argo CD behavior for the tunnel stack.
---

After you edit a setting on a running install of the [tunnel stack](https://platform.claude.com/docs/en/agents-and-tools/mcp-tunnels/claude-enterprise/overview#how-it-works), [apply the change](https://platform.claude.com/docs/en/agents-and-tools/mcp-tunnels/claude-enterprise/apply-a-change#apply-a-change). On Argo CD or `kubectl apply`, follow the Helm instructions unless a section or tab names your tool.

If you already have a research preview tunnel in claude.ai, first read [Upgrading from research preview](https://platform.claude.com/docs/en/agents-and-tools/mcp-tunnels/claude-enterprise/migration#upgrading-from-research-preview). The page for such a tunnel shows a **Beta** badge or **Beta token**, or has no **Connect tokens** section.

## Proxy settings

These fields configure `mcp-proxy`, not a [forward proxy](https://platform.claude.com/docs/en/agents-and-tools/mcp-tunnels/claude-enterprise/forward-proxy). Only `routes` is required. A dot marks a nested key. The proxy doesn’t start when its configuration holds an unrecognized key.

| Field | Default | Description |
| ----- | ----- | ----- |
| `routes` | None | A map from route name to `scheme://host:port` with no path |
| `upstream.allowed_ips` | `10.0.0.0/8`, `172.16.0.0/12`, `192.168.0.0/16` | The IPv4 addresses or ranges that the proxy can connect to (in place of the whole default list) |
| `upstream.tls.ca_file` | None | The path of a CA bundle that verifies `https://` routes |
| `upstream.tls.include_system_cas` | `false` | For `https://` routes, whether the proxy trusts public CAs and any CA that you added to the image |
| `log_level` | `info` | `debug`, `info`, `warn`, or `error` |

An `https://` route needs `include_system_cas: true` or `ca_file`, whose bundle you mount in the proxy’s container.

| Deployment | Where to set the fields | How to mount the bundle |
| ----- | ----- | ----- |
| Helm | Under `gateway.config` in `values.yaml` | `gateway.extraVolumes` and `gateway.extraVolumeMounts` |
| Docker Compose | In `config/mcp-proxy.yaml` | A read-only bind mount on the `mcp-proxy` service |

### Allow another address range

If the proxy logs [`IP validation failed`](https://platform.claude.com/docs/en/agents-and-tools/mcp-tunnels/claude-enterprise/troubleshooting#proxy-logs-ip-validation-failed) for an MCP server, allow the address only if it’s legitimate, such as one in a Kubernetes Service range outside RFC 1918.

<Warning>
  IP validation is the proxy’s protection against server-side request forgery, and `0.0.0.0/0` or `disable_ip_validation` removes it.
</Warning>

Keep IP validation on, and allow the address in `upstream.allowed_ips`:

<Steps>
  <Step title="List the ranges">
    Put the narrowest covering range in these lines. Also list each private range that your other servers use, such as `10.0.0.0/8`, because the list replaces the default ranges.

    ```yaml
    upstream:
      allowed_ips:
        - 10.0.0.0/8
        - 100.64.12.0/22   # example: a cluster Service range outside RFC 1918
    ```
  </Step>

  <Step title="Add the lines to your configuration">
    Merge the lines without adding a second `upstream` key:

    * **Helm:** Indented under `gateway.config` in `values.yaml`
    * **Docker Compose:** At the top level of `config/mcp-proxy.yaml`
  </Step>

  <Step title="Put the ranges in use">
    [Apply the change](https://platform.claude.com/docs/en/agents-and-tools/mcp-tunnels/claude-enterprise/apply-a-change#apply-a-change).
  </Step>
</Steps>

## Helm chart values

To read all values, run `helm show values` with the chart address from [Install the chart](https://platform.claude.com/docs/en/agents-and-tools/mcp-tunnels/claude-enterprise/setup#install-the-chart). Don’t repeat a key in `values.yaml`, because Helm keeps only its last block and gives no warning.

| Case | Values |
| ----- | ----- |
| Tainted nodes | `tolerations` and, to keep the pods on those nodes, `nodeSelector` |
| Limited or default-deny egress | [Egress policy](https://platform.claude.com/docs/en/agents-and-tools/mcp-tunnels/claude-enterprise/configuration#egress-policy) |
| Your own registry | [Private registry](https://platform.claude.com/docs/en/agents-and-tools/mcp-tunnels/claude-enterprise/configuration#use-your-own-registry) |

### Egress policy

To limit the tunnel pods’ egress, set `networkPolicy.egress.enabled: true`. An empty `networkPolicy.egress.mcpServers` list allows all pods in the release’s namespace, and the first entry ends that default. List each server that you route to, including those in that namespace. The policy takes effect only if your network plugin enforces NetworkPolicy.

The sample in [Set the forward proxy’s address](https://platform.claude.com/docs/en/agents-and-tools/mcp-tunnels/claude-enterprise/forward-proxy#set-the-address) shows `mcpServers` entries. Copy its other values only behind a forward proxy.

With default-deny egress in the cluster, also write your own rules for the chart’s other pods, by their `app.kubernetes.io/component` label:

| Label | Connections to allow |
| ----- | ----- |
| `setup` | DNS, the Kubernetes API server, and either `api.anthropic.com` on port 443 or your forward proxy |
| `cert-renew` | DNS and the Kubernetes API server |

## Helm upgrade options

`gateway.drainSeconds` sets how long a stopping tunnel client gives open calls to end: 60 seconds by default, 300 at most.

If you lost the chart digest, find the installed version and its digest with [MCP tunnel releases](https://platform.claude.com/docs/en/agents-and-tools/mcp-tunnels/claude-enterprise/releases). Or, [upgrade to a new release](https://platform.claude.com/docs/en/agents-and-tools/mcp-tunnels/claude-enterprise/migration#upgrade-to-a-new-release).

### Rollout strategy at the tunnel client limit

If you must run at the [tunnel client limit](https://platform.claude.com/docs/en/agents-and-tools/mcp-tunnels/claude-enterprise/limits#tunnel-limits) on Helm, use a strategy that stops an old pod before it starts a new one.

<Warning>
  With this strategy and one replica, the cluster has no connection during a rollout, and it stays down if the new pod can’t connect.
</Warning>

Add `strategy` under the existing `gateway` key, and [apply the change](https://platform.claude.com/docs/en/agents-and-tools/mcp-tunnels/claude-enterprise/apply-a-change#apply-a-change).

```yaml values.yaml
gateway:
  strategy:
    type: RollingUpdate
    rollingUpdate: {maxSurge: 0, maxUnavailable: 1}
```

## Private registry

To run the tunnel stack from your own registry, follow these steps:

<Steps>
  <Step title="Verify before you copy">
    [Verify the release](https://platform.claude.com/docs/en/agents-and-tools/mcp-tunnels/claude-enterprise/setup#verify-the-release) at the public addresses.
  </Step>

  <Step title="Copy the release">
    Copy the release by digest with a tool that keeps the digest, such as `crane copy`.
  </Step>

  <Step title="Use the copies">
    Point your deployment at the copies:

    * **Docker Compose:** Set `PROXY_IMAGE` and `TUNNEL_CLIENT_IMAGE` in `.env`.
    * **Helm:** List your pull Secret under `imagePullSecrets`. Under `gateway.image` and `tunnel.client.image`, set only `repository`, so that the chart’s digests apply. For images that you [built for a forward proxy](https://platform.claude.com/docs/en/agents-and-tools/mcp-tunnels/claude-enterprise/forward-proxy#add-the-ca-to-the-images), also set `digest`.
  </Step>
</Steps>

Copy the new images before each upgrade.

## Keep forward proxy images current

If you built images for a forward proxy, repeat only the five steps in [Add the forward proxy’s CA to the images](https://platform.claude.com/docs/en/agents-and-tools/mcp-tunnels/claude-enterprise/forward-proxy#add-the-ca-to-the-images), including pinning the digests, at these times:

* **Before each upgrade:** Build on the new release, because an upgrade keeps the digests that you pinned.
* **Before the forward proxy’s CA changes:** Put both the old and the new certificate in `forward-proxy-ca.crt`, the only time that it holds two CAs. After you pin the digests, [apply the change](https://platform.claude.com/docs/en/agents-and-tools/mcp-tunnels/claude-enterprise/apply-a-change#apply-a-change).
* **After the forward proxy’s CA changes:** Build, pin, and apply again with only the new certificate.

## Install names

If an existing install is named `mcp-tunnel`, leave it alone, because reusing its name can replace the running stack. Give the new install a name such as `mcp-tunnel-3`.

Keep `mcp-tunnel` in a Helm release name. Otherwise, the Deployment, Secret, and Job names start with `<release-name>-mcp-tunnel`, and these pages’ commands don’t find them.

For the new install only, use its name in place of `mcp-tunnel` in each step and command (in setup and later):

* **Helm:** Use it for the release and the namespace. The certificates’ Secret takes the same name. Work in a new directory, so that the existing install keeps its `values.yaml` and `rendered.yaml`.
* **Argo CD:** Use it for the Application and its namespace.
* **Docker Compose:** Use it for the deployment directory, which holds `docker-compose.yaml`, because Compose names a project after its directory.

## Setup runs on Argo CD

Each full sync runs the setup component, unless `setup.skip` is `true` or you use your own server certificate. The component stores the certificates in a Secret with the Application’s name.

Later syncs depend on [who creates the certificates](https://platform.claude.com/docs/en/agents-and-tools/mcp-tunnels/claude-enterprise/certificates#choose-who-creates-the-certificates):

* **Setup token:** After its first successful run, the component makes no API call, so syncs work without the token.
* **Your own CA:** Keep the CA’s Secret out of the Application’s manifests, where a prune or cascading delete could remove it. After the first sync, set `setup.skip: true` in your chart values, and sync again. The component can’t check your CA or domain against the tunnel. As a result, a run after a change to the CA’s Secret or `tunnel.domain` can give running pods a certificate that the tunnel doesn’t trust.

With your own CA, run one full sync with `setup.skip: false` in each of these cases, then set it back to `true`:

* A new CA (at the sync in [Replace your own CA](https://platform.claude.com/docs/en/agents-and-tools/mcp-tunnels/claude-enterprise/replace-the-ca#replace-your-own-ca))
* A new cluster
* The loss of the Secret that the component created
* A new tunnel ID or domain (at the sync that corrects a [wrong MCP tunnel domain or ID](https://platform.claude.com/docs/en/agents-and-tools/mcp-tunnels/claude-enterprise/correct-a-domain-or-id#correct-a-wrong-tunnel-domain-or-id))

## More on MCP tunnels

<CardGroup cols={2}>
  <Card title="How MCP tunnels work" icon="link" href="https://platform.claude.com/docs/en/agents-and-tools/mcp-tunnels/claude-enterprise/overview">
    Get access and follow a request’s path.
  </Card>

  <Card title="Set up with Helm" icon="rocket" href="https://platform.claude.com/docs/en/agents-and-tools/mcp-tunnels/claude-enterprise/setup">
    Deploy on Kubernetes and test a tool call.
  </Card>

  <Card title="Set up with Docker Compose" icon="rocket" href="https://platform.claude.com/docs/en/agents-and-tools/mcp-tunnels/claude-enterprise/setup-docker-compose">
    Deploy on a Linux host and test a tool call.
  </Card>

  <Card title="Expiry and renewal" icon="clock" href="https://platform.claude.com/docs/en/agents-and-tools/mcp-tunnels/claude-enterprise/maintain">
    Track when tokens and certificates expire.
  </Card>

  <Card title="Migration" icon="code" href="https://platform.claude.com/docs/en/agents-and-tools/mcp-tunnels/claude-enterprise/migration">
    Upgrade a release or leave research preview.
  </Card>

  <Card title="Troubleshooting" icon="tool" href="https://platform.claude.com/docs/en/agents-and-tools/mcp-tunnels/claude-enterprise/troubleshooting">
    Match a symptom or an error to its fix.
  </Card>
</CardGroup>

## More reference

<CardGroup cols={2}>
  <Card title="Network requirements" icon="link" href="https://platform.claude.com/docs/en/agents-and-tools/mcp-tunnels/claude-enterprise/network-requirements">
    Hostnames, ports, and forward proxy settings.
  </Card>

  <Card title="Limits and credentials" icon="list" href="https://platform.claude.com/docs/en/agents-and-tools/mcp-tunnels/claude-enterprise/limits">
    Credential lifetimes and maximums.
  </Card>

  <Card title="Security model" icon="shield" href="https://platform.claude.com/docs/en/agents-and-tools/mcp-tunnels/claude-enterprise/security">
    What a tunnel protects and what remains.
  </Card>

  <Card title="Setup repairs" icon="tool" href="https://platform.claude.com/docs/en/agents-and-tools/mcp-tunnels/claude-enterprise/repairs">
    Run setup again or revoke an unused CA.
  </Card>

  <Card title="Releases" icon="list" href="https://platform.claude.com/docs/en/agents-and-tools/mcp-tunnels/claude-enterprise/releases">
    Versions and digests.
  </Card>

  <Card title="Wrong domain or ID" icon="tool" href="https://platform.claude.com/docs/en/agents-and-tools/mcp-tunnels/claude-enterprise/correct-a-domain-or-id">
    Correct the value that setup stored.
  </Card>
</CardGroup>